---
# generated by https://github.com/hashicorp/terraform-plugin-docs
page_title: "anthropic_beta_agent Resource - Anthropic"
subcategory: ""
description: |-
  A Managed Agents agent.
---

# anthropic_beta_agent (Resource)

A Managed Agents `agent`.

## Example Usage

```terraform
resource "anthropic_beta_agent" "example_beta_agent" {
  model = {
    id     = "claude-opus-5-5"
    effort = { high = {} }
    speed  = "standard"
  }
  name        = "My First Agent"
  description = "A general-purpose starter agent."
  metadata    = { foo = "bar" }
  multiagent  = { multiagent_20261001 = { workflows = { enabled = {} } } }
  system      = "You are a general-purpose agent that can research, write code, run commands, and use connected tools to complete the user's task end to end."
  tools       = [{ agent_toolset_20260401 = {} }]
}
```

<!-- schema generated by tfplugindocs -->
## Schema

### Required

- `model` (Attributes) Model identifier. Accepts the [model string](https://platform.claude.com/docs/en/about-claude/models/overview#latest-models-comparison), e.g. `claude-opus-5-5`, or a `model_config` object for additional configuration control (see [below for nested schema](#nestedatt--model))
- `name` (String) Human-readable name for the agent.

### Optional

- `betas` (List of String) Values to send in the `anthropic-beta` header, in addition to `managed-agents-2026-04-01` (always sent) and the provider's `betas`. Changing only this list updates the resource in place. If the API stops accepting a value, correct the list and run `terraform apply -refresh=false`.
- `deletion_protection` (Boolean) Whether Terraform refuses to destroy or replace the agent, which archives it. Defaults to `true`. To destroy or replace it, set this to `false` and apply that change first.
- `description` (String) Description of what the agent does.
- `execution_identity` (Attributes) Execution principal for runs of this agent. Omitting it, sending null, or sending `{"type": "service_account"}` stores the default. (see [below for nested schema](#nestedatt--execution_identity))
- `mcp_servers` (Attributes List) MCP servers this agent connects to. Maximum 20. Names must be unique within the array. Every server must be referenced by an `mcp_toolset` in `tools`; unreferenced servers are rejected. See the [MCP connector guide](https://platform.claude.com/docs/en/managed-agents/mcp-connector). (see [below for nested schema](#nestedatt--mcp_servers))
- `metadata` (Map of String) Arbitrary key-value metadata. Maximum 16 pairs, keys up to 64 chars, values up to 512 chars.
- `multiagent` (Attributes) Multiagent orchestration configuration. (see [below for nested schema](#nestedatt--multiagent))
- `skills` (Attributes List) Skills available to the agent. (see [below for nested schema](#nestedatt--skills))
- `system` (String) System prompt for the agent.
- `tools` (Attributes List) Tool configurations available to the agent. Maximum of 256 tools across all toolsets allowed. (see [below for nested schema](#nestedatt--tools))

### Read-Only

- `archived_at` (String) When the agent was archived. Null if not archived.
- `created_at` (String) A timestamp in RFC 3339 format
- `id` (String) The ID of this resource.
- `updated_at` (String) A timestamp in RFC 3339 format
- `version` (Number) The agent's current version. Starts at 1 and increments when the agent is modified.

<a id="nestedatt--model"></a>
### Nested Schema for `model`

Required:

- `id` (String) The model that will power your agent.

See [models](https://docs.anthropic.com/en/docs/models-overview) for additional details and options.

Optional:

- `effort` (Attributes) How hard Claude works on each inference call. On create, omitting it resolves the per-model default; on update, omitting it leaves the stored value unchanged, unless the model `id` changes. (see [below for nested schema](#nestedatt--model--effort))
- `inference_geo` (String) Geographic region for model inference. When unset, requests fall through to the workspace's default_inference_geo. On update, `model` is whole-object replacement — omitting inference_geo clears it.
- `speed` (String) Inference speed mode. `fast` provides significantly faster output token generation at premium pricing. Defaults to `standard`. Not all models support `fast`; invalid combinations are rejected at create time.

Removing it from the configuration keeps the current value until the model `id` changes.
Available values: "standard", "fast".

<a id="nestedatt--model--effort"></a>
### Nested Schema for `model.effort`

Optional:

- `high` (Attributes) (see [below for nested schema](#nestedatt--model--effort--high))
- `low` (Attributes) (see [below for nested schema](#nestedatt--model--effort--low))
- `max` (Attributes) (see [below for nested schema](#nestedatt--model--effort--max))
- `medium` (Attributes) (see [below for nested schema](#nestedatt--model--effort--medium))
- `xhigh` (Attributes) (see [below for nested schema](#nestedatt--model--effort--xhigh))

<a id="nestedatt--model--effort--high"></a>
### Nested Schema for `model.effort.high`


<a id="nestedatt--model--effort--low"></a>
### Nested Schema for `model.effort.low`


<a id="nestedatt--model--effort--max"></a>
### Nested Schema for `model.effort.max`


<a id="nestedatt--model--effort--medium"></a>
### Nested Schema for `model.effort.medium`


<a id="nestedatt--model--effort--xhigh"></a>
### Nested Schema for `model.effort.xhigh`




<a id="nestedatt--execution_identity"></a>
### Nested Schema for `execution_identity`

Optional:

- `aws_role` (Attributes) (see [below for nested schema](#nestedatt--execution_identity--aws_role))
- `service_account` (Attributes) (see [below for nested schema](#nestedatt--execution_identity--service_account))

<a id="nestedatt--execution_identity--aws_role"></a>
### Nested Schema for `execution_identity.aws_role`

Optional:

- `role_arn` (String) The IAM role's ARN, e.g. "arn:aws:iam::123456789012:role/my-agent-runner". Maximum 2048 characters.


<a id="nestedatt--execution_identity--service_account"></a>
### Nested Schema for `execution_identity.service_account`



<a id="nestedatt--mcp_servers"></a>
### Nested Schema for `mcp_servers`

Required:

- `url` (Attributes) (see [below for nested schema](#nestedatt--mcp_servers--url))

<a id="nestedatt--mcp_servers--url"></a>
### Nested Schema for `mcp_servers.url`

Optional:

- `name` (String) Unique name for this server, referenced by mcp_toolset configurations. 1-255 characters.
- `url` (String, Sensitive) Endpoint URL for the MCP server.



<a id="nestedatt--multiagent"></a>
### Nested Schema for `multiagent`

Optional:

- `coordinator` (Attributes) (see [below for nested schema](#nestedatt--multiagent--coordinator))
- `multiagent_20261001` (Attributes) (see [below for nested schema](#nestedatt--multiagent--multiagent_20261001))

<a id="nestedatt--multiagent--coordinator"></a>
### Nested Schema for `multiagent.coordinator`

Optional:

- `agents` (Attributes List) Agents the coordinator may spawn as session threads. 1–20 entries. Each entry is an agent ID string, a versioned `{"type":"agent","id","version"}` reference, or `{"type":"self"}` to allow recursive self-invocation. Entries must reference distinct agents (after resolving `self` and string forms); at most one `self`. Referenced agents must exist, must not be archived, and must not themselves have `multiagent` set (depth limit 1). (see [below for nested schema](#nestedatt--multiagent--coordinator--agents))

<a id="nestedatt--multiagent--coordinator--agents"></a>
### Nested Schema for `multiagent.coordinator.agents`

Optional:

- `advisor` (Attributes) (see [below for nested schema](#nestedatt--multiagent--coordinator--agents--advisor))
- `agent` (Attributes) (see [below for nested schema](#nestedatt--multiagent--coordinator--agents--agent))
- `self` (Attributes) If this entry is replaced with another agent outside Terraform, the plan does not show the change. (see [below for nested schema](#nestedatt--multiagent--coordinator--agents--self))

<a id="nestedatt--multiagent--coordinator--agents--advisor"></a>
### Nested Schema for `multiagent.coordinator.agents.advisor`

Optional:

- `model` (String) A Claude model id. The model must be permitted as an advisor for this agent's model.


<a id="nestedatt--multiagent--coordinator--agents--agent"></a>
### Nested Schema for `multiagent.coordinator.agents.agent`

Optional:

- `id` (String) The `agent` ID.
- `version` (Number) The specific `agent` version to use. If you omit it, it stays at the version that was latest when you added the agent, and removing it keeps the current version. An omitted version moves to the latest when `id` or the entry's position in a list changes. To follow new versions, set it to the agent's `version`. Must be at least 1 if specified.


<a id="nestedatt--multiagent--coordinator--agents--self"></a>
### Nested Schema for `multiagent.coordinator.agents.self`




<a id="nestedatt--multiagent--multiagent_20261001"></a>
### Nested Schema for `multiagent.multiagent_20261001`

Optional:

- `advisor` (Attributes) Whether the session's primary thread can consult an advisor model. Defaults to disabled.
Removing it from the configuration keeps the current value. (see [below for nested schema](#nestedatt--multiagent--multiagent_20261001--advisor))
- `subagents` (Attributes) Whether the agent can spawn session threads. Defaults to enabled.
Removing it from the configuration keeps the current value. (see [below for nested schema](#nestedatt--multiagent--multiagent_20261001--subagents))
- `workflows` (Attributes) Whether the agent can start workflow runs. Defaults to enabled.
Removing it from the configuration keeps the current value. (see [below for nested schema](#nestedatt--multiagent--multiagent_20261001--workflows))

<a id="nestedatt--multiagent--multiagent_20261001--advisor"></a>
### Nested Schema for `multiagent.multiagent_20261001.advisor`

Optional:

- `disabled` (Attributes) (see [below for nested schema](#nestedatt--multiagent--multiagent_20261001--advisor--disabled))
- `enabled` (Attributes) (see [below for nested schema](#nestedatt--multiagent--multiagent_20261001--advisor--enabled))

<a id="nestedatt--multiagent--multiagent_20261001--advisor--disabled"></a>
### Nested Schema for `multiagent.multiagent_20261001.advisor.disabled`


<a id="nestedatt--multiagent--multiagent_20261001--advisor--enabled"></a>
### Nested Schema for `multiagent.multiagent_20261001.advisor.enabled`

Optional:

- `model` (String) A Claude model id. The model must be permitted as an advisor for this agent's model.



<a id="nestedatt--multiagent--multiagent_20261001--subagents"></a>
### Nested Schema for `multiagent.multiagent_20261001.subagents`

Optional:

- `disabled` (Attributes) (see [below for nested schema](#nestedatt--multiagent--multiagent_20261001--subagents--disabled))
- `enabled` (Attributes) (see [below for nested schema](#nestedatt--multiagent--multiagent_20261001--subagents--enabled))

<a id="nestedatt--multiagent--multiagent_20261001--subagents--disabled"></a>
### Nested Schema for `multiagent.multiagent_20261001.subagents.disabled`


<a id="nestedatt--multiagent--multiagent_20261001--subagents--enabled"></a>
### Nested Schema for `multiagent.multiagent_20261001.subagents.enabled`

Optional:

- `inline_agents` (Attributes) Whether the agent can define inline agents when it spawns session threads. Defaults to enabled.
Removing it from the configuration keeps the current value. (see [below for nested schema](#nestedatt--multiagent--multiagent_20261001--subagents--enabled--inline_agents))
- `predefined_agents` (Attributes List) Predefined agents that this agent can spawn as session threads. At most 20. Defaults to null. Null and an empty list both mean no predefined agents. This list is separate from `workflows.predefined_agents`, and an agent in one list is not added to the other. (see [below for nested schema](#nestedatt--multiagent--multiagent_20261001--subagents--enabled--predefined_agents))

<a id="nestedatt--multiagent--multiagent_20261001--subagents--enabled--inline_agents"></a>
### Nested Schema for `multiagent.multiagent_20261001.subagents.enabled.inline_agents`

Optional:

- `disabled` (Attributes) (see [below for nested schema](#nestedatt--multiagent--multiagent_20261001--subagents--enabled--inline_agents--disabled))
- `enabled` (Attributes) (see [below for nested schema](#nestedatt--multiagent--multiagent_20261001--subagents--enabled--inline_agents--enabled))

<a id="nestedatt--multiagent--multiagent_20261001--subagents--enabled--inline_agents--disabled"></a>
### Nested Schema for `multiagent.multiagent_20261001.subagents.enabled.inline_agents.disabled`


<a id="nestedatt--multiagent--multiagent_20261001--subagents--enabled--inline_agents--enabled"></a>
### Nested Schema for `multiagent.multiagent_20261001.subagents.enabled.inline_agents.enabled`



<a id="nestedatt--multiagent--multiagent_20261001--subagents--enabled--predefined_agents"></a>
### Nested Schema for `multiagent.multiagent_20261001.subagents.enabled.predefined_agents`

Optional:

- `agent` (Attributes) (see [below for nested schema](#nestedatt--multiagent--multiagent_20261001--subagents--enabled--predefined_agents--agent))
- `self` (Attributes) If this entry is replaced with another agent outside Terraform, the plan does not show the change. (see [below for nested schema](#nestedatt--multiagent--multiagent_20261001--subagents--enabled--predefined_agents--self))

<a id="nestedatt--multiagent--multiagent_20261001--subagents--enabled--predefined_agents--agent"></a>
### Nested Schema for `multiagent.multiagent_20261001.subagents.enabled.predefined_agents.agent`

Optional:

- `id` (String) The `agent` ID.
- `version` (Number) The specific `agent` version to use. If you omit it, it stays at the version that was latest when you added the agent, and removing it keeps the current version. An omitted version moves to the latest when `id` or the entry's position in a list changes. To follow new versions, set it to the agent's `version`. Must be at least 1 if specified.


<a id="nestedatt--multiagent--multiagent_20261001--subagents--enabled--predefined_agents--self"></a>
### Nested Schema for `multiagent.multiagent_20261001.subagents.enabled.predefined_agents.self`





<a id="nestedatt--multiagent--multiagent_20261001--workflows"></a>
### Nested Schema for `multiagent.multiagent_20261001.workflows`

Optional:

- `disabled` (Attributes) (see [below for nested schema](#nestedatt--multiagent--multiagent_20261001--workflows--disabled))
- `enabled` (Attributes) (see [below for nested schema](#nestedatt--multiagent--multiagent_20261001--workflows--enabled))

<a id="nestedatt--multiagent--multiagent_20261001--workflows--disabled"></a>
### Nested Schema for `multiagent.multiagent_20261001.workflows.disabled`


<a id="nestedatt--multiagent--multiagent_20261001--workflows--enabled"></a>
### Nested Schema for `multiagent.multiagent_20261001.workflows.enabled`

Optional:

- `inline_agents` (Attributes) Whether a run's plan can define inline agents. Defaults to enabled.
Removing it from the configuration keeps the current value. (see [below for nested schema](#nestedatt--multiagent--multiagent_20261001--workflows--enabled--inline_agents))
- `predefined_agents` (Attributes List) Predefined agents that a run's plan can use. At most 20. Defaults to null. Null and an empty list both mean no predefined agents. This list is separate from `subagents.predefined_agents`, and an agent in one list is not added to the other. (see [below for nested schema](#nestedatt--multiagent--multiagent_20261001--workflows--enabled--predefined_agents))

<a id="nestedatt--multiagent--multiagent_20261001--workflows--enabled--inline_agents"></a>
### Nested Schema for `multiagent.multiagent_20261001.workflows.enabled.inline_agents`

Optional:

- `disabled` (Attributes) (see [below for nested schema](#nestedatt--multiagent--multiagent_20261001--workflows--enabled--inline_agents--disabled))
- `enabled` (Attributes) (see [below for nested schema](#nestedatt--multiagent--multiagent_20261001--workflows--enabled--inline_agents--enabled))

<a id="nestedatt--multiagent--multiagent_20261001--workflows--enabled--inline_agents--disabled"></a>
### Nested Schema for `multiagent.multiagent_20261001.workflows.enabled.inline_agents.disabled`


<a id="nestedatt--multiagent--multiagent_20261001--workflows--enabled--inline_agents--enabled"></a>
### Nested Schema for `multiagent.multiagent_20261001.workflows.enabled.inline_agents.enabled`



<a id="nestedatt--multiagent--multiagent_20261001--workflows--enabled--predefined_agents"></a>
### Nested Schema for `multiagent.multiagent_20261001.workflows.enabled.predefined_agents`

Optional:

- `agent` (Attributes) (see [below for nested schema](#nestedatt--multiagent--multiagent_20261001--workflows--enabled--predefined_agents--agent))
- `self` (Attributes) If this entry is replaced with another agent outside Terraform, the plan does not show the change. (see [below for nested schema](#nestedatt--multiagent--multiagent_20261001--workflows--enabled--predefined_agents--self))

<a id="nestedatt--multiagent--multiagent_20261001--workflows--enabled--predefined_agents--agent"></a>
### Nested Schema for `multiagent.multiagent_20261001.workflows.enabled.predefined_agents.agent`

Optional:

- `id` (String) The `agent` ID.
- `version` (Number) The specific `agent` version to use. If you omit it, it stays at the version that was latest when you added the agent, and removing it keeps the current version. An omitted version moves to the latest when `id` or the entry's position in a list changes. To follow new versions, set it to the agent's `version`. Must be at least 1 if specified.


<a id="nestedatt--multiagent--multiagent_20261001--workflows--enabled--predefined_agents--self"></a>
### Nested Schema for `multiagent.multiagent_20261001.workflows.enabled.predefined_agents.self`







<a id="nestedatt--skills"></a>
### Nested Schema for `skills`

Optional:

- `anthropic` (Attributes) (see [below for nested schema](#nestedatt--skills--anthropic))
- `custom` (Attributes) (see [below for nested schema](#nestedatt--skills--custom))

<a id="nestedatt--skills--anthropic"></a>
### Nested Schema for `skills.anthropic`

Optional:

- `skill_id` (String) Identifier of the Anthropic skill (e.g., "xlsx").
- `version` (String) Version to pin. Defaults to latest if omitted.
Removing it from the configuration keeps the current value, but editing or moving the list entry can reset it.


<a id="nestedatt--skills--custom"></a>
### Nested Schema for `skills.custom`

Optional:

- `skill_id` (String) Tagged ID of the custom skill (e.g., "skill_01XJ5...").
- `version` (String) Version to pin. Defaults to latest if omitted.
Removing it from the configuration keeps the current value, but editing or moving the list entry can reset it.



<a id="nestedatt--tools"></a>
### Nested Schema for `tools`

Optional:

- `agent_toolset_20260401` (Attributes) (see [below for nested schema](#nestedatt--tools--agent_toolset_20260401))
- `custom` (Attributes) (see [below for nested schema](#nestedatt--tools--custom))
- `mcp_toolset` (Attributes) (see [below for nested schema](#nestedatt--tools--mcp_toolset))

<a id="nestedatt--tools--agent_toolset_20260401"></a>
### Nested Schema for `tools.agent_toolset_20260401`

Optional:

- `configs` (Attributes List) Per-tool configuration overrides. (see [below for nested schema](#nestedatt--tools--agent_toolset_20260401--configs))
- `default_config` (Attributes) Default configuration applied to all tools in this set. (see [below for nested schema](#nestedatt--tools--agent_toolset_20260401--default_config))

<a id="nestedatt--tools--agent_toolset_20260401--configs"></a>
### Nested Schema for `tools.agent_toolset_20260401.configs`

Optional:

- `bash` (Attributes) (see [below for nested schema](#nestedatt--tools--agent_toolset_20260401--configs--bash))
- `edit` (Attributes) (see [below for nested schema](#nestedatt--tools--agent_toolset_20260401--configs--edit))
- `glob` (Attributes) (see [below for nested schema](#nestedatt--tools--agent_toolset_20260401--configs--glob))
- `grep` (Attributes) (see [below for nested schema](#nestedatt--tools--agent_toolset_20260401--configs--grep))
- `read` (Attributes) (see [below for nested schema](#nestedatt--tools--agent_toolset_20260401--configs--read))
- `web_fetch` (Attributes) (see [below for nested schema](#nestedatt--tools--agent_toolset_20260401--configs--web_fetch))
- `web_search` (Attributes) (see [below for nested schema](#nestedatt--tools--agent_toolset_20260401--configs--web_search))
- `write` (Attributes) (see [below for nested schema](#nestedatt--tools--agent_toolset_20260401--configs--write))

<a id="nestedatt--tools--agent_toolset_20260401--configs--bash"></a>
### Nested Schema for `tools.agent_toolset_20260401.configs.bash`

Optional:

- `enabled` (Boolean) Whether this tool is enabled and available to Claude. Overrides the default_config setting.
- `permission_policy` (Attributes) Permission policy for this tool. Controls whether tool calls are auto-approved or require confirmation. (see [below for nested schema](#nestedatt--tools--agent_toolset_20260401--configs--bash--permission_policy))

<a id="nestedatt--tools--agent_toolset_20260401--configs--bash--permission_policy"></a>
### Nested Schema for `tools.agent_toolset_20260401.configs.bash.permission_policy`

Optional:

- `always_allow` (Attributes) (see [below for nested schema](#nestedatt--tools--agent_toolset_20260401--configs--bash--permission_policy--always_allow))
- `always_ask` (Attributes) (see [below for nested schema](#nestedatt--tools--agent_toolset_20260401--configs--bash--permission_policy--always_ask))
- `auto` (Attributes) (see [below for nested schema](#nestedatt--tools--agent_toolset_20260401--configs--bash--permission_policy--auto))

<a id="nestedatt--tools--agent_toolset_20260401--configs--bash--permission_policy--always_allow"></a>
### Nested Schema for `tools.agent_toolset_20260401.configs.bash.permission_policy.always_allow`


<a id="nestedatt--tools--agent_toolset_20260401--configs--bash--permission_policy--always_ask"></a>
### Nested Schema for `tools.agent_toolset_20260401.configs.bash.permission_policy.always_ask`


<a id="nestedatt--tools--agent_toolset_20260401--configs--bash--permission_policy--auto"></a>
### Nested Schema for `tools.agent_toolset_20260401.configs.bash.permission_policy.auto`




<a id="nestedatt--tools--agent_toolset_20260401--configs--edit"></a>
### Nested Schema for `tools.agent_toolset_20260401.configs.edit`

Optional:

- `enabled` (Boolean) Whether this tool is enabled and available to Claude. Overrides the default_config setting.
- `permission_policy` (Attributes) Permission policy for this tool. Controls whether tool calls are auto-approved or require confirmation. (see [below for nested schema](#nestedatt--tools--agent_toolset_20260401--configs--edit--permission_policy))

<a id="nestedatt--tools--agent_toolset_20260401--configs--edit--permission_policy"></a>
### Nested Schema for `tools.agent_toolset_20260401.configs.edit.permission_policy`

Optional:

- `always_allow` (Attributes) (see [below for nested schema](#nestedatt--tools--agent_toolset_20260401--configs--edit--permission_policy--always_allow))
- `always_ask` (Attributes) (see [below for nested schema](#nestedatt--tools--agent_toolset_20260401--configs--edit--permission_policy--always_ask))
- `auto` (Attributes) (see [below for nested schema](#nestedatt--tools--agent_toolset_20260401--configs--edit--permission_policy--auto))

<a id="nestedatt--tools--agent_toolset_20260401--configs--edit--permission_policy--always_allow"></a>
### Nested Schema for `tools.agent_toolset_20260401.configs.edit.permission_policy.always_allow`


<a id="nestedatt--tools--agent_toolset_20260401--configs--edit--permission_policy--always_ask"></a>
### Nested Schema for `tools.agent_toolset_20260401.configs.edit.permission_policy.always_ask`


<a id="nestedatt--tools--agent_toolset_20260401--configs--edit--permission_policy--auto"></a>
### Nested Schema for `tools.agent_toolset_20260401.configs.edit.permission_policy.auto`




<a id="nestedatt--tools--agent_toolset_20260401--configs--glob"></a>
### Nested Schema for `tools.agent_toolset_20260401.configs.glob`

Optional:

- `enabled` (Boolean) Whether this tool is enabled and available to Claude. Overrides the default_config setting.
- `permission_policy` (Attributes) Permission policy for this tool. Controls whether tool calls are auto-approved or require confirmation. (see [below for nested schema](#nestedatt--tools--agent_toolset_20260401--configs--glob--permission_policy))

<a id="nestedatt--tools--agent_toolset_20260401--configs--glob--permission_policy"></a>
### Nested Schema for `tools.agent_toolset_20260401.configs.glob.permission_policy`

Optional:

- `always_allow` (Attributes) (see [below for nested schema](#nestedatt--tools--agent_toolset_20260401--configs--glob--permission_policy--always_allow))
- `always_ask` (Attributes) (see [below for nested schema](#nestedatt--tools--agent_toolset_20260401--configs--glob--permission_policy--always_ask))
- `auto` (Attributes) (see [below for nested schema](#nestedatt--tools--agent_toolset_20260401--configs--glob--permission_policy--auto))

<a id="nestedatt--tools--agent_toolset_20260401--configs--glob--permission_policy--always_allow"></a>
### Nested Schema for `tools.agent_toolset_20260401.configs.glob.permission_policy.always_allow`


<a id="nestedatt--tools--agent_toolset_20260401--configs--glob--permission_policy--always_ask"></a>
### Nested Schema for `tools.agent_toolset_20260401.configs.glob.permission_policy.always_ask`


<a id="nestedatt--tools--agent_toolset_20260401--configs--glob--permission_policy--auto"></a>
### Nested Schema for `tools.agent_toolset_20260401.configs.glob.permission_policy.auto`




<a id="nestedatt--tools--agent_toolset_20260401--configs--grep"></a>
### Nested Schema for `tools.agent_toolset_20260401.configs.grep`

Optional:

- `enabled` (Boolean) Whether this tool is enabled and available to Claude. Overrides the default_config setting.
- `permission_policy` (Attributes) Permission policy for this tool. Controls whether tool calls are auto-approved or require confirmation. (see [below for nested schema](#nestedatt--tools--agent_toolset_20260401--configs--grep--permission_policy))

<a id="nestedatt--tools--agent_toolset_20260401--configs--grep--permission_policy"></a>
### Nested Schema for `tools.agent_toolset_20260401.configs.grep.permission_policy`

Optional:

- `always_allow` (Attributes) (see [below for nested schema](#nestedatt--tools--agent_toolset_20260401--configs--grep--permission_policy--always_allow))
- `always_ask` (Attributes) (see [below for nested schema](#nestedatt--tools--agent_toolset_20260401--configs--grep--permission_policy--always_ask))
- `auto` (Attributes) (see [below for nested schema](#nestedatt--tools--agent_toolset_20260401--configs--grep--permission_policy--auto))

<a id="nestedatt--tools--agent_toolset_20260401--configs--grep--permission_policy--always_allow"></a>
### Nested Schema for `tools.agent_toolset_20260401.configs.grep.permission_policy.always_allow`


<a id="nestedatt--tools--agent_toolset_20260401--configs--grep--permission_policy--always_ask"></a>
### Nested Schema for `tools.agent_toolset_20260401.configs.grep.permission_policy.always_ask`


<a id="nestedatt--tools--agent_toolset_20260401--configs--grep--permission_policy--auto"></a>
### Nested Schema for `tools.agent_toolset_20260401.configs.grep.permission_policy.auto`




<a id="nestedatt--tools--agent_toolset_20260401--configs--read"></a>
### Nested Schema for `tools.agent_toolset_20260401.configs.read`

Optional:

- `enabled` (Boolean) Whether this tool is enabled and available to Claude. Overrides the default_config setting.
- `permission_policy` (Attributes) Permission policy for this tool. Controls whether tool calls are auto-approved or require confirmation. (see [below for nested schema](#nestedatt--tools--agent_toolset_20260401--configs--read--permission_policy))

<a id="nestedatt--tools--agent_toolset_20260401--configs--read--permission_policy"></a>
### Nested Schema for `tools.agent_toolset_20260401.configs.read.permission_policy`

Optional:

- `always_allow` (Attributes) (see [below for nested schema](#nestedatt--tools--agent_toolset_20260401--configs--read--permission_policy--always_allow))
- `always_ask` (Attributes) (see [below for nested schema](#nestedatt--tools--agent_toolset_20260401--configs--read--permission_policy--always_ask))
- `auto` (Attributes) (see [below for nested schema](#nestedatt--tools--agent_toolset_20260401--configs--read--permission_policy--auto))

<a id="nestedatt--tools--agent_toolset_20260401--configs--read--permission_policy--always_allow"></a>
### Nested Schema for `tools.agent_toolset_20260401.configs.read.permission_policy.always_allow`


<a id="nestedatt--tools--agent_toolset_20260401--configs--read--permission_policy--always_ask"></a>
### Nested Schema for `tools.agent_toolset_20260401.configs.read.permission_policy.always_ask`


<a id="nestedatt--tools--agent_toolset_20260401--configs--read--permission_policy--auto"></a>
### Nested Schema for `tools.agent_toolset_20260401.configs.read.permission_policy.auto`




<a id="nestedatt--tools--agent_toolset_20260401--configs--web_fetch"></a>
### Nested Schema for `tools.agent_toolset_20260401.configs.web_fetch`

Optional:

- `allowed_domains` (List of String) Only fetch URLs whose host is one of these domains or a subdomain of one. Each entry is a plain hostname like "docs.example.com" (no scheme, port, or path). At most 64 entries; an empty list is rejected (omit the field instead). Cannot be combined with blocked_domains.
- `blocked_domains` (List of String) Never fetch URLs whose host is one of these domains or a subdomain of one. Each entry is a plain hostname like "ads.example.com" (no scheme, port, or path). At most 64 entries; an empty list is rejected (omit the field instead). Cannot be combined with allowed_domains.
- `enabled` (Boolean) Whether this tool is enabled and available to Claude. Overrides the default_config setting.
- `max_content_tokens` (Number) Maximum number of tokens of fetched text content to include in context per call. Does not apply to binary content such as PDFs.
- `permission_policy` (Attributes) Permission policy for this tool. Controls whether tool calls are auto-approved or require confirmation. (see [below for nested schema](#nestedatt--tools--agent_toolset_20260401--configs--web_fetch--permission_policy))
- `url_sources` (Attributes) Which sources contribute URLs the tool may fetch. Omit to allow every source. (see [below for nested schema](#nestedatt--tools--agent_toolset_20260401--configs--web_fetch--url_sources))

<a id="nestedatt--tools--agent_toolset_20260401--configs--web_fetch--permission_policy"></a>
### Nested Schema for `tools.agent_toolset_20260401.configs.web_fetch.permission_policy`

Optional:

- `always_allow` (Attributes) (see [below for nested schema](#nestedatt--tools--agent_toolset_20260401--configs--web_fetch--permission_policy--always_allow))
- `always_ask` (Attributes) (see [below for nested schema](#nestedatt--tools--agent_toolset_20260401--configs--web_fetch--permission_policy--always_ask))
- `auto` (Attributes) (see [below for nested schema](#nestedatt--tools--agent_toolset_20260401--configs--web_fetch--permission_policy--auto))

<a id="nestedatt--tools--agent_toolset_20260401--configs--web_fetch--permission_policy--always_allow"></a>
### Nested Schema for `tools.agent_toolset_20260401.configs.web_fetch.permission_policy.always_allow`


<a id="nestedatt--tools--agent_toolset_20260401--configs--web_fetch--permission_policy--always_ask"></a>
### Nested Schema for `tools.agent_toolset_20260401.configs.web_fetch.permission_policy.always_ask`


<a id="nestedatt--tools--agent_toolset_20260401--configs--web_fetch--permission_policy--auto"></a>
### Nested Schema for `tools.agent_toolset_20260401.configs.web_fetch.permission_policy.auto`



<a id="nestedatt--tools--agent_toolset_20260401--configs--web_fetch--url_sources"></a>
### Nested Schema for `tools.agent_toolset_20260401.configs.web_fetch.url_sources`

Optional:

- `client_tool_results` (Attributes) Which custom tools' results contribute URLs that may be fetched: "all" (the default), "none", or an only or except list. Each name in a list must be a custom tool in the same tools array. (see [below for nested schema](#nestedatt--tools--agent_toolset_20260401--configs--web_fetch--url_sources--client_tool_results))
- `server_tool_results` (Attributes) Which of the web_search and web_fetch tools' results contribute URLs that may be fetched: "all" (the default), "none", or an only or except list. Each name in a list must be "web_search" or "web_fetch". (see [below for nested schema](#nestedatt--tools--agent_toolset_20260401--configs--web_fetch--url_sources--server_tool_results))
- `user_input` (Attributes) Whether URLs in the text of user messages may be fetched: "all" (the default) or "none". (see [below for nested schema](#nestedatt--tools--agent_toolset_20260401--configs--web_fetch--url_sources--user_input))

<a id="nestedatt--tools--agent_toolset_20260401--configs--web_fetch--url_sources--client_tool_results"></a>
### Nested Schema for `tools.agent_toolset_20260401.configs.web_fetch.url_sources.client_tool_results`

Optional:

- `all` (Attributes) (see [below for nested schema](#nestedatt--tools--agent_toolset_20260401--configs--web_fetch--url_sources--client_tool_results--all))
- `except` (Attributes) (see [below for nested schema](#nestedatt--tools--agent_toolset_20260401--configs--web_fetch--url_sources--client_tool_results--except))
- `none` (Attributes) (see [below for nested schema](#nestedatt--tools--agent_toolset_20260401--configs--web_fetch--url_sources--client_tool_results--none))
- `only` (Attributes) (see [below for nested schema](#nestedatt--tools--agent_toolset_20260401--configs--web_fetch--url_sources--client_tool_results--only))

<a id="nestedatt--tools--agent_toolset_20260401--configs--web_fetch--url_sources--client_tool_results--all"></a>
### Nested Schema for `tools.agent_toolset_20260401.configs.web_fetch.url_sources.client_tool_results.all`


<a id="nestedatt--tools--agent_toolset_20260401--configs--web_fetch--url_sources--client_tool_results--except"></a>
### Nested Schema for `tools.agent_toolset_20260401.configs.web_fetch.url_sources.client_tool_results.except`

Optional:

- `tools` (Attributes List) The tools whose results do not contribute. Between 1 and 128 entries, each with a different name. An empty list is rejected; use "all" to leave out no tool's results. (see [below for nested schema](#nestedatt--tools--agent_toolset_20260401--configs--web_fetch--url_sources--client_tool_results--except--tools))

<a id="nestedatt--tools--agent_toolset_20260401--configs--web_fetch--url_sources--client_tool_results--except--tools"></a>
### Nested Schema for `tools.agent_toolset_20260401.configs.web_fetch.url_sources.client_tool_results.except.tools`

Required:

- `name` (String) Name of the tool. Compared exactly, so upper and lower case letters are different.



<a id="nestedatt--tools--agent_toolset_20260401--configs--web_fetch--url_sources--client_tool_results--none"></a>
### Nested Schema for `tools.agent_toolset_20260401.configs.web_fetch.url_sources.client_tool_results.none`


<a id="nestedatt--tools--agent_toolset_20260401--configs--web_fetch--url_sources--client_tool_results--only"></a>
### Nested Schema for `tools.agent_toolset_20260401.configs.web_fetch.url_sources.client_tool_results.only`

Optional:

- `tools` (Attributes List) The tools whose results contribute. Between 1 and 128 entries, each with a different name. An empty list is rejected; use "none" to allow no tool's results. (see [below for nested schema](#nestedatt--tools--agent_toolset_20260401--configs--web_fetch--url_sources--client_tool_results--only--tools))

<a id="nestedatt--tools--agent_toolset_20260401--configs--web_fetch--url_sources--client_tool_results--only--tools"></a>
### Nested Schema for `tools.agent_toolset_20260401.configs.web_fetch.url_sources.client_tool_results.only.tools`

Required:

- `name` (String) Name of the tool. Compared exactly, so upper and lower case letters are different.




<a id="nestedatt--tools--agent_toolset_20260401--configs--web_fetch--url_sources--server_tool_results"></a>
### Nested Schema for `tools.agent_toolset_20260401.configs.web_fetch.url_sources.server_tool_results`

Optional:

- `all` (Attributes) (see [below for nested schema](#nestedatt--tools--agent_toolset_20260401--configs--web_fetch--url_sources--server_tool_results--all))
- `except` (Attributes) (see [below for nested schema](#nestedatt--tools--agent_toolset_20260401--configs--web_fetch--url_sources--server_tool_results--except))
- `none` (Attributes) (see [below for nested schema](#nestedatt--tools--agent_toolset_20260401--configs--web_fetch--url_sources--server_tool_results--none))
- `only` (Attributes) (see [below for nested schema](#nestedatt--tools--agent_toolset_20260401--configs--web_fetch--url_sources--server_tool_results--only))

<a id="nestedatt--tools--agent_toolset_20260401--configs--web_fetch--url_sources--server_tool_results--all"></a>
### Nested Schema for `tools.agent_toolset_20260401.configs.web_fetch.url_sources.server_tool_results.all`


<a id="nestedatt--tools--agent_toolset_20260401--configs--web_fetch--url_sources--server_tool_results--except"></a>
### Nested Schema for `tools.agent_toolset_20260401.configs.web_fetch.url_sources.server_tool_results.except`

Optional:

- `tools` (Attributes List) The tools whose results do not contribute. Between 1 and 128 entries, each with a different name. An empty list is rejected; use "all" to leave out no tool's results. (see [below for nested schema](#nestedatt--tools--agent_toolset_20260401--configs--web_fetch--url_sources--server_tool_results--except--tools))

<a id="nestedatt--tools--agent_toolset_20260401--configs--web_fetch--url_sources--server_tool_results--except--tools"></a>
### Nested Schema for `tools.agent_toolset_20260401.configs.web_fetch.url_sources.server_tool_results.except.tools`

Required:

- `name` (String) Name of the tool. Compared exactly, so upper and lower case letters are different.



<a id="nestedatt--tools--agent_toolset_20260401--configs--web_fetch--url_sources--server_tool_results--none"></a>
### Nested Schema for `tools.agent_toolset_20260401.configs.web_fetch.url_sources.server_tool_results.none`


<a id="nestedatt--tools--agent_toolset_20260401--configs--web_fetch--url_sources--server_tool_results--only"></a>
### Nested Schema for `tools.agent_toolset_20260401.configs.web_fetch.url_sources.server_tool_results.only`

Optional:

- `tools` (Attributes List) The tools whose results contribute. Between 1 and 128 entries, each with a different name. An empty list is rejected; use "none" to allow no tool's results. (see [below for nested schema](#nestedatt--tools--agent_toolset_20260401--configs--web_fetch--url_sources--server_tool_results--only--tools))

<a id="nestedatt--tools--agent_toolset_20260401--configs--web_fetch--url_sources--server_tool_results--only--tools"></a>
### Nested Schema for `tools.agent_toolset_20260401.configs.web_fetch.url_sources.server_tool_results.only.tools`

Required:

- `name` (String) Name of the tool. Compared exactly, so upper and lower case letters are different.




<a id="nestedatt--tools--agent_toolset_20260401--configs--web_fetch--url_sources--user_input"></a>
### Nested Schema for `tools.agent_toolset_20260401.configs.web_fetch.url_sources.user_input`

Optional:

- `all` (Attributes) (see [below for nested schema](#nestedatt--tools--agent_toolset_20260401--configs--web_fetch--url_sources--user_input--all))
- `none` (Attributes) (see [below for nested schema](#nestedatt--tools--agent_toolset_20260401--configs--web_fetch--url_sources--user_input--none))

<a id="nestedatt--tools--agent_toolset_20260401--configs--web_fetch--url_sources--user_input--all"></a>
### Nested Schema for `tools.agent_toolset_20260401.configs.web_fetch.url_sources.user_input.all`


<a id="nestedatt--tools--agent_toolset_20260401--configs--web_fetch--url_sources--user_input--none"></a>
### Nested Schema for `tools.agent_toolset_20260401.configs.web_fetch.url_sources.user_input.none`





<a id="nestedatt--tools--agent_toolset_20260401--configs--web_search"></a>
### Nested Schema for `tools.agent_toolset_20260401.configs.web_search`

Optional:

- `allowed_domains` (List of String) Only return search results whose host is one of these domains or a subdomain of one. Each entry is a plain hostname like "docs.example.com" (no scheme or port; an optional path suffix is accepted). At most 64 entries; an empty list is rejected (omit the field instead). Cannot be combined with blocked_domains.
- `blocked_domains` (List of String) Never return search results whose host is one of these domains or a subdomain of one. Each entry is a plain hostname like "ads.example.com" (no scheme or port; an optional path suffix is accepted). At most 64 entries; an empty list is rejected (omit the field instead). Cannot be combined with allowed_domains.
- `enabled` (Boolean) Whether this tool is enabled and available to Claude. Overrides the default_config setting.
- `permission_policy` (Attributes) Permission policy for this tool. Controls whether tool calls are auto-approved or require confirmation. (see [below for nested schema](#nestedatt--tools--agent_toolset_20260401--configs--web_search--permission_policy))
- `user_location` (Attributes) Approximate user location for search result localization. (see [below for nested schema](#nestedatt--tools--agent_toolset_20260401--configs--web_search--user_location))

<a id="nestedatt--tools--agent_toolset_20260401--configs--web_search--permission_policy"></a>
### Nested Schema for `tools.agent_toolset_20260401.configs.web_search.permission_policy`

Optional:

- `always_allow` (Attributes) (see [below for nested schema](#nestedatt--tools--agent_toolset_20260401--configs--web_search--permission_policy--always_allow))
- `always_ask` (Attributes) (see [below for nested schema](#nestedatt--tools--agent_toolset_20260401--configs--web_search--permission_policy--always_ask))
- `auto` (Attributes) (see [below for nested schema](#nestedatt--tools--agent_toolset_20260401--configs--web_search--permission_policy--auto))

<a id="nestedatt--tools--agent_toolset_20260401--configs--web_search--permission_policy--always_allow"></a>
### Nested Schema for `tools.agent_toolset_20260401.configs.web_search.permission_policy.always_allow`


<a id="nestedatt--tools--agent_toolset_20260401--configs--web_search--permission_policy--always_ask"></a>
### Nested Schema for `tools.agent_toolset_20260401.configs.web_search.permission_policy.always_ask`


<a id="nestedatt--tools--agent_toolset_20260401--configs--web_search--permission_policy--auto"></a>
### Nested Schema for `tools.agent_toolset_20260401.configs.web_search.permission_policy.auto`



<a id="nestedatt--tools--agent_toolset_20260401--configs--web_search--user_location"></a>
### Nested Schema for `tools.agent_toolset_20260401.configs.web_search.user_location`

Optional:

- `city` (String) City name.
- `country` (String) Two-letter ISO 3166-1 country code, uppercase.
- `region` (String) Region or state name.
- `timezone` (String) IANA timezone identifier, e.g. "America/Los_Angeles".



<a id="nestedatt--tools--agent_toolset_20260401--configs--write"></a>
### Nested Schema for `tools.agent_toolset_20260401.configs.write`

Optional:

- `enabled` (Boolean) Whether this tool is enabled and available to Claude. Overrides the default_config setting.
- `permission_policy` (Attributes) Permission policy for this tool. Controls whether tool calls are auto-approved or require confirmation. (see [below for nested schema](#nestedatt--tools--agent_toolset_20260401--configs--write--permission_policy))

<a id="nestedatt--tools--agent_toolset_20260401--configs--write--permission_policy"></a>
### Nested Schema for `tools.agent_toolset_20260401.configs.write.permission_policy`

Optional:

- `always_allow` (Attributes) (see [below for nested schema](#nestedatt--tools--agent_toolset_20260401--configs--write--permission_policy--always_allow))
- `always_ask` (Attributes) (see [below for nested schema](#nestedatt--tools--agent_toolset_20260401--configs--write--permission_policy--always_ask))
- `auto` (Attributes) (see [below for nested schema](#nestedatt--tools--agent_toolset_20260401--configs--write--permission_policy--auto))

<a id="nestedatt--tools--agent_toolset_20260401--configs--write--permission_policy--always_allow"></a>
### Nested Schema for `tools.agent_toolset_20260401.configs.write.permission_policy.always_allow`


<a id="nestedatt--tools--agent_toolset_20260401--configs--write--permission_policy--always_ask"></a>
### Nested Schema for `tools.agent_toolset_20260401.configs.write.permission_policy.always_ask`


<a id="nestedatt--tools--agent_toolset_20260401--configs--write--permission_policy--auto"></a>
### Nested Schema for `tools.agent_toolset_20260401.configs.write.permission_policy.auto`





<a id="nestedatt--tools--agent_toolset_20260401--default_config"></a>
### Nested Schema for `tools.agent_toolset_20260401.default_config`

Optional:

- `enabled` (Boolean) Whether tools are enabled and available to Claude by default. Defaults to true if not specified.
Removing it from the configuration keeps the current value, but editing or moving the list entry can reset it.
- `permission_policy` (Attributes) Default permission policy for tools. Controls whether tool calls are auto-approved or require confirmation. Defaults to always_allow. (see [below for nested schema](#nestedatt--tools--agent_toolset_20260401--default_config--permission_policy))

<a id="nestedatt--tools--agent_toolset_20260401--default_config--permission_policy"></a>
### Nested Schema for `tools.agent_toolset_20260401.default_config.permission_policy`

Optional:

- `always_allow` (Attributes) (see [below for nested schema](#nestedatt--tools--agent_toolset_20260401--default_config--permission_policy--always_allow))
- `always_ask` (Attributes) (see [below for nested schema](#nestedatt--tools--agent_toolset_20260401--default_config--permission_policy--always_ask))
- `auto` (Attributes) (see [below for nested schema](#nestedatt--tools--agent_toolset_20260401--default_config--permission_policy--auto))

<a id="nestedatt--tools--agent_toolset_20260401--default_config--permission_policy--always_allow"></a>
### Nested Schema for `tools.agent_toolset_20260401.default_config.permission_policy.always_allow`


<a id="nestedatt--tools--agent_toolset_20260401--default_config--permission_policy--always_ask"></a>
### Nested Schema for `tools.agent_toolset_20260401.default_config.permission_policy.always_ask`


<a id="nestedatt--tools--agent_toolset_20260401--default_config--permission_policy--auto"></a>
### Nested Schema for `tools.agent_toolset_20260401.default_config.permission_policy.auto`





<a id="nestedatt--tools--custom"></a>
### Nested Schema for `tools.custom`

Optional:

- `description` (String) Description of what the tool does, shown to the agent to help it decide when to use the tool.
- `input_schema` (String) JSON Schema defining the expected input parameters for the tool.
- `name` (String) Unique name for the tool. 1-128 characters; letters, digits, underscores, and hyphens.
- `permission_policy` (Attributes) Permission policy for this tool, evaluated by the server for each call. The decision is in `evaluated_permission` on the call's `agent.custom_tool_use` event. On allow the client runs the tool and sends `user.custom_tool_result`. On ask the client first answers with `user.tool_confirmation` naming the event id and, if it allowed the call, runs the tool and sends `user.custom_tool_result` for the same id. On deny the client does not run the tool: the server closes the call with an error result itself, any result the client sends for that id has no effect, and the agent continues. Defaults to always_allow.

Removing it resets it to the default, except on Amazon Bedrock. There, removing it keeps the current value, but editing or moving the list entry can reset it. (see [below for nested schema](#nestedatt--tools--custom--permission_policy))

<a id="nestedatt--tools--custom--permission_policy"></a>
### Nested Schema for `tools.custom.permission_policy`

Optional:

- `always_allow` (Attributes) (see [below for nested schema](#nestedatt--tools--custom--permission_policy--always_allow))
- `always_ask` (Attributes) (see [below for nested schema](#nestedatt--tools--custom--permission_policy--always_ask))
- `auto` (Attributes) (see [below for nested schema](#nestedatt--tools--custom--permission_policy--auto))

<a id="nestedatt--tools--custom--permission_policy--always_allow"></a>
### Nested Schema for `tools.custom.permission_policy.always_allow`


<a id="nestedatt--tools--custom--permission_policy--always_ask"></a>
### Nested Schema for `tools.custom.permission_policy.always_ask`


<a id="nestedatt--tools--custom--permission_policy--auto"></a>
### Nested Schema for `tools.custom.permission_policy.auto`




<a id="nestedatt--tools--mcp_toolset"></a>
### Nested Schema for `tools.mcp_toolset`

Optional:

- `configs` (Attributes List) Per-tool configuration overrides. (see [below for nested schema](#nestedatt--tools--mcp_toolset--configs))
- `default_config` (Attributes) Default configuration for all tools from this server. (see [below for nested schema](#nestedatt--tools--mcp_toolset--default_config))
- `mcp_server_name` (String) Name of the MCP server. Must match a server name from the mcp_servers array. 1-255 characters.

<a id="nestedatt--tools--mcp_toolset--configs"></a>
### Nested Schema for `tools.mcp_toolset.configs`

Required:

- `name` (String) Name of the MCP tool to configure. 1-128 characters.

Optional:

- `enabled` (Boolean) Whether this tool is enabled. Overrides the `default_config` setting.
- `permission_policy` (Attributes) Permission policy for this tool. Overrides the `default_config` setting. (see [below for nested schema](#nestedatt--tools--mcp_toolset--configs--permission_policy))

<a id="nestedatt--tools--mcp_toolset--configs--permission_policy"></a>
### Nested Schema for `tools.mcp_toolset.configs.permission_policy`

Optional:

- `always_allow` (Attributes) (see [below for nested schema](#nestedatt--tools--mcp_toolset--configs--permission_policy--always_allow))
- `always_ask` (Attributes) (see [below for nested schema](#nestedatt--tools--mcp_toolset--configs--permission_policy--always_ask))
- `auto` (Attributes) (see [below for nested schema](#nestedatt--tools--mcp_toolset--configs--permission_policy--auto))

<a id="nestedatt--tools--mcp_toolset--configs--permission_policy--always_allow"></a>
### Nested Schema for `tools.mcp_toolset.configs.permission_policy.always_allow`


<a id="nestedatt--tools--mcp_toolset--configs--permission_policy--always_ask"></a>
### Nested Schema for `tools.mcp_toolset.configs.permission_policy.always_ask`


<a id="nestedatt--tools--mcp_toolset--configs--permission_policy--auto"></a>
### Nested Schema for `tools.mcp_toolset.configs.permission_policy.auto`




<a id="nestedatt--tools--mcp_toolset--default_config"></a>
### Nested Schema for `tools.mcp_toolset.default_config`

Optional:

- `enabled` (Boolean) Whether tools are enabled by default. Defaults to true if not specified.
Removing it from the configuration keeps the current value, but editing or moving the list entry can reset it.
- `permission_policy` (Attributes) Default permission policy for tools from this server. Defaults to always_ask. (see [below for nested schema](#nestedatt--tools--mcp_toolset--default_config--permission_policy))

<a id="nestedatt--tools--mcp_toolset--default_config--permission_policy"></a>
### Nested Schema for `tools.mcp_toolset.default_config.permission_policy`

Optional:

- `always_allow` (Attributes) (see [below for nested schema](#nestedatt--tools--mcp_toolset--default_config--permission_policy--always_allow))
- `always_ask` (Attributes) (see [below for nested schema](#nestedatt--tools--mcp_toolset--default_config--permission_policy--always_ask))
- `auto` (Attributes) (see [below for nested schema](#nestedatt--tools--mcp_toolset--default_config--permission_policy--auto))

<a id="nestedatt--tools--mcp_toolset--default_config--permission_policy--always_allow"></a>
### Nested Schema for `tools.mcp_toolset.default_config.permission_policy.always_allow`


<a id="nestedatt--tools--mcp_toolset--default_config--permission_policy--always_ask"></a>
### Nested Schema for `tools.mcp_toolset.default_config.permission_policy.always_ask`


<a id="nestedatt--tools--mcp_toolset--default_config--permission_policy--auto"></a>
### Nested Schema for `tools.mcp_toolset.default_config.permission_policy.auto`

## Import

Import is supported using the following syntax:

The [`terraform import` command](https://developer.hashicorp.com/terraform/cli/commands/import) can be used, for example:

```shell
terraform import anthropic_beta_agent.example_beta_agent '<agent_id>'
```
