---
# generated by https://github.com/hashicorp/terraform-plugin-docs
page_title: "anthropic_beta_bedrock_agent Resource - Anthropic"
subcategory: ""
description: |-
  A Managed Agents agent on Amazon Bedrock.
---

# anthropic_beta_bedrock_agent (Resource)

A Managed Agents `agent` on Amazon Bedrock.

## Example Usage

```terraform
resource "anthropic_beta_bedrock_agent" "example_beta_bedrock_agent" {
  execution_identity = {
    aws_role = { role_arn = "arn:aws:iam::111122223333:role/ExampleAgentRole" }
  }
  model       = { id = "us.anthropic.claude-sonnet-5-5" }
  name        = "My First Agent"
  description = "A general-purpose starter agent."
  metadata    = { foo = "bar" }
  multiagent  = { coordinator = { agents = [{ self = {} }] } }
  skills      = [{ sandbox_path = { path = "/workspace/skills" } }]
  system      = "You are a general-purpose agent that can research, write code, run commands, and use connected tools to complete the user's task end to end."
  tools       = [{ agent_toolset_20260401 = {} }]
}
```

<!-- schema generated by tfplugindocs -->
## Schema

### Required

- `execution_identity` (Attributes) The IAM role, in your account, that a session of this agent can take when its create-session request names no role (see the text of `execution_identity` on create session), as an object: `{"type": "aws_role", "role_arn": "<role ARN>"}`. This field is required: if a create-agent request names no role, or an empty one, Amazon Bedrock refuses it with a 400 error. This field does not limit the roles of the agent's sessions: a create-session request can name another role. It is not the execution role of the session's sandbox. Only a caller that signs in as an IAM role can send a role, so only such a caller can create an agent.
Cannot be updated in place: changing it replaces (destroys and re-creates) the resource. (see [below for nested schema](#nestedatt--execution_identity))
- `model` (Attributes) Model identifier. Amazon Bedrock takes an inference profile ID, such as `us.anthropic.claude-sonnet-5-5`. The prefix of the ID, such as `us.`, `eu.` or `global.`, decides where the model runs. Amazon Bedrock refuses these with a 400 error: a Claude model name (`claude-sonnet-5-5`), an ID with no geography prefix (`anthropic.claude-sonnet-5-5`) and an inference profile ARN. Send the inference profile ID as a string, or as `id` in an object. (see [below for nested schema](#nestedatt--model))
- `name` (String) Human-readable name for the agent.

### Optional

- `betas` (List of String) Values to send in the `anthropic-beta` header, in addition to `managed-agents-2026-04-01` (always sent) and the provider's `betas`. Changing only this list updates the resource in place. If the API stops accepting a value, correct the list and run `terraform apply -refresh=false`.
- `deletion_protection` (Boolean) Whether Terraform refuses to destroy or replace the agent, which archives it. Defaults to `true`. To destroy or replace it, set this to `false` and apply that change first.
- `description` (String) Description of what the agent does.
- `mcp_servers` (Attributes List) MCP servers this agent connects to. Maximum 20. Names must be unique within the array. Every server must be referenced by an `mcp_toolset` in `tools`; unreferenced servers are rejected. Null is treated as an empty array. (see [below for nested schema](#nestedatt--mcp_servers))
- `metadata` (Map of String) Arbitrary key-value metadata. Maximum 16 pairs, keys up to 64 chars, values up to 512 chars.
- `multiagent` (Attributes) Multiagent orchestration configuration. Amazon Bedrock supports only the `coordinator` type: a request with any other type fails with a 400 error. (see [below for nested schema](#nestedatt--multiagent))
- `skills` (Attributes List) Folders of skills available to the agent. Maximum 20. Null is treated as an empty array. (see [below for nested schema](#nestedatt--skills))
- `system` (String) System prompt for the agent.
- `tools` (Attributes List) Tool configurations available to the agent. Maximum 256. Null is treated as an empty array. `web_fetch` and `web_search` are not supported on Amazon Bedrock: a `configs` entry that names either fails with a 400 error. (see [below for nested schema](#nestedatt--tools))

### Read-Only

- `archived_at` (String) When the agent was archived. Null if not archived.
- `created_at` (String) When version 1 was created. The same on every version.
- `created_by` (Attributes) The caller that created the agent. The same on every version. Null when no creator was recorded. (see [below for nested schema](#nestedatt--created_by))
- `id` (String) Unique identifier of the agent.
- `resource_arn` (String) ARN of the agent itself, not of an IAM role. It never changes. Null for an agent that was created without one.
- `updated_at` (String) When this version was written.
- `version` (Number) The agent's current version. Starts at 1 and increments when an update changes the agent.

<a id="nestedatt--execution_identity"></a>
### Nested Schema for `execution_identity`

Required:

- `aws_role` (Attributes) (see [below for nested schema](#nestedatt--execution_identity--aws_role))

<a id="nestedatt--execution_identity--aws_role"></a>
### Nested Schema for `execution_identity.aws_role`

Optional:

- `role_arn` (String) The IAM role's ARN, e.g. "arn:aws:iam::123456789012:role/my-agent-runner". Maximum 2048 characters.



<a id="nestedatt--model"></a>
### Nested Schema for `model`

Required:

- `id` (String) The inference profile ID of the model, such as `us.anthropic.claude-sonnet-5-5`.

Optional:

- `effort` (Attributes) How hard Claude works on each inference call. When omitted, the model's default level applies, if the model has one. An agent update that omits it and sends the stored model ID keeps the stored level, if the model still accepts that level. (see [below for nested schema](#nestedatt--model--effort))

Read-Only:

- `inference_geo` (String) Geographic region for model inference. When unset, requests fall through to the workspace's default_inference_geo.
- `speed` (String) Inference speed mode. `fast` provides significantly faster output token generation at premium pricing. Defaults to `standard`. Not all models support `fast`; invalid combinations are rejected at create time.
Available values: "standard", "fast".

<a id="nestedatt--model--effort"></a>
### Nested Schema for `model.effort`

Optional:

- `high` (Attributes) (see [below for nested schema](#nestedatt--model--effort--high))
- `low` (Attributes) (see [below for nested schema](#nestedatt--model--effort--low))
- `max` (Attributes) (see [below for nested schema](#nestedatt--model--effort--max))
- `medium` (Attributes) (see [below for nested schema](#nestedatt--model--effort--medium))
- `xhigh` (Attributes) (see [below for nested schema](#nestedatt--model--effort--xhigh))

<a id="nestedatt--model--effort--high"></a>
### Nested Schema for `model.effort.high`


<a id="nestedatt--model--effort--low"></a>
### Nested Schema for `model.effort.low`


<a id="nestedatt--model--effort--max"></a>
### Nested Schema for `model.effort.max`


<a id="nestedatt--model--effort--medium"></a>
### Nested Schema for `model.effort.medium`


<a id="nestedatt--model--effort--xhigh"></a>
### Nested Schema for `model.effort.xhigh`




<a id="nestedatt--mcp_servers"></a>
### Nested Schema for `mcp_servers`

Required:

- `aws_agentcore_gateway` (Attributes) (see [below for nested schema](#nestedatt--mcp_servers--aws_agentcore_gateway))

<a id="nestedatt--mcp_servers--aws_agentcore_gateway"></a>
### Nested Schema for `mcp_servers.aws_agentcore_gateway`

Optional:

- `gateway_arn` (String) ARN of the gateway. Each server of an agent names a different gateway.
- `name` (String) Unique name for this server, referenced by mcp_toolset configurations. 1-255 characters.



<a id="nestedatt--multiagent"></a>
### Nested Schema for `multiagent`

Required:

- `coordinator` (Attributes) (see [below for nested schema](#nestedatt--multiagent--coordinator))

<a id="nestedatt--multiagent--coordinator"></a>
### Nested Schema for `multiagent.coordinator`

Optional:

- `agents` (Attributes List) Agents the coordinator may spawn as session threads. 1–20 entries. Each entry is an agent ID string, a versioned `{"type":"agent","id","version"}` reference, or `{"type":"self"}` to allow recursive self-invocation. Entries must reference distinct agents (after resolving `self` and string forms); at most one `self`. No two entries can name agents with the same name, in any letter case. Referenced agents must exist, must not be archived, and must not themselves have `multiagent` set (depth limit 1). (see [below for nested schema](#nestedatt--multiagent--coordinator--agents))

<a id="nestedatt--multiagent--coordinator--agents"></a>
### Nested Schema for `multiagent.coordinator.agents`

Optional:

- `agent` (Attributes) (see [below for nested schema](#nestedatt--multiagent--coordinator--agents--agent))
- `self` (Attributes) If this entry is replaced with another agent outside Terraform, the plan does not show the change. (see [below for nested schema](#nestedatt--multiagent--coordinator--agents--self))

<a id="nestedatt--multiagent--coordinator--agents--agent"></a>
### Nested Schema for `multiagent.coordinator.agents.agent`

Optional:

- `id` (String) The `agent` ID.
- `version` (Number) The specific `agent` version to use. If you omit it, it stays at the version that was latest when you added the agent, and removing it keeps the current version. An omitted version moves to the latest when `id` or the entry's position in a list changes. To follow new versions, set it to the agent's `version`. Must be at least 1 if specified.


<a id="nestedatt--multiagent--coordinator--agents--self"></a>
### Nested Schema for `multiagent.coordinator.agents.self`





<a id="nestedatt--skills"></a>
### Nested Schema for `skills`

Optional:

- `s3_mount` (Attributes) (see [below for nested schema](#nestedatt--skills--s3_mount))
- `sandbox_path` (Attributes) (see [below for nested schema](#nestedatt--skills--sandbox_path))

<a id="nestedatt--skills--s3_mount"></a>
### Nested Schema for `skills.s3_mount`

Optional:

- `mount_path` (String) Where the folder is mounted in the sandbox: a path under `/mnt/` of letters, digits, `.`, `_`, `-` and `/`, with no empty, "." or ".." segment and no trailing `/`. Up to 1024 characters, and up to 255 characters in each segment. A segment is the text between two `/`, or the text after the last `/`. Not `/mnt/workspace`, `/mnt/memory`, or anything under either.
- `region` (String) AWS Region of the bucket, such as `us-east-1`.
- `s3_uri` (String) The S3 folder, as `s3://bucket/folder/` with one or more folder names. Up to 1024 characters, with any `{session_id}` filled in. The bucket must be a general purpose bucket. Use the bucket's name, not an access point alias. A folder name can be the template variable `{session_id}`. Send those characters as written: the service replaces them with each session's own ID when that session is created.


<a id="nestedatt--skills--sandbox_path"></a>
### Nested Schema for `skills.sandbox_path`

Optional:

- `path` (String) Absolute path of the folder. Up to 1024 printable ASCII characters, with no ".." segment and no template variable. Not `/mnt/memory` or anything under it, because sessions write there.



<a id="nestedatt--tools"></a>
### Nested Schema for `tools`

Optional:

- `agent_toolset_20260401` (Attributes) (see [below for nested schema](#nestedatt--tools--agent_toolset_20260401))
- `custom` (Attributes) (see [below for nested schema](#nestedatt--tools--custom))
- `mcp_toolset` (Attributes) (see [below for nested schema](#nestedatt--tools--mcp_toolset))
- `memory_toolset_20261030` (Attributes) (see [below for nested schema](#nestedatt--tools--memory_toolset_20261030))

<a id="nestedatt--tools--agent_toolset_20260401"></a>
### Nested Schema for `tools.agent_toolset_20260401`

Optional:

- `configs` (Attributes List) Per-tool configuration overrides. (see [below for nested schema](#nestedatt--tools--agent_toolset_20260401--configs))
- `default_config` (Attributes) Default configuration applied to all tools in this set. (see [below for nested schema](#nestedatt--tools--agent_toolset_20260401--default_config))

<a id="nestedatt--tools--agent_toolset_20260401--configs"></a>
### Nested Schema for `tools.agent_toolset_20260401.configs`

Optional:

- `bash` (Attributes) (see [below for nested schema](#nestedatt--tools--agent_toolset_20260401--configs--bash))
- `edit` (Attributes) (see [below for nested schema](#nestedatt--tools--agent_toolset_20260401--configs--edit))
- `glob` (Attributes) (see [below for nested schema](#nestedatt--tools--agent_toolset_20260401--configs--glob))
- `grep` (Attributes) (see [below for nested schema](#nestedatt--tools--agent_toolset_20260401--configs--grep))
- `read` (Attributes) (see [below for nested schema](#nestedatt--tools--agent_toolset_20260401--configs--read))
- `web_fetch` (Attributes) (see [below for nested schema](#nestedatt--tools--agent_toolset_20260401--configs--web_fetch))
- `web_search` (Attributes) (see [below for nested schema](#nestedatt--tools--agent_toolset_20260401--configs--web_search))
- `write` (Attributes) (see [below for nested schema](#nestedatt--tools--agent_toolset_20260401--configs--write))

<a id="nestedatt--tools--agent_toolset_20260401--configs--bash"></a>
### Nested Schema for `tools.agent_toolset_20260401.configs.bash`

Optional:

- `enabled` (Boolean) Whether this tool is enabled and available to Claude. Overrides the default_config setting.
- `permission_policy` (Attributes) Permission policy for this tool. Controls whether tool calls are auto-approved or require confirmation. (see [below for nested schema](#nestedatt--tools--agent_toolset_20260401--configs--bash--permission_policy))

<a id="nestedatt--tools--agent_toolset_20260401--configs--bash--permission_policy"></a>
### Nested Schema for `tools.agent_toolset_20260401.configs.bash.permission_policy`

Optional:

- `always_allow` (Attributes) (see [below for nested schema](#nestedatt--tools--agent_toolset_20260401--configs--bash--permission_policy--always_allow))
- `always_ask` (Attributes) (see [below for nested schema](#nestedatt--tools--agent_toolset_20260401--configs--bash--permission_policy--always_ask))
- `auto` (Attributes) (see [below for nested schema](#nestedatt--tools--agent_toolset_20260401--configs--bash--permission_policy--auto))

<a id="nestedatt--tools--agent_toolset_20260401--configs--bash--permission_policy--always_allow"></a>
### Nested Schema for `tools.agent_toolset_20260401.configs.bash.permission_policy.always_allow`


<a id="nestedatt--tools--agent_toolset_20260401--configs--bash--permission_policy--always_ask"></a>
### Nested Schema for `tools.agent_toolset_20260401.configs.bash.permission_policy.always_ask`


<a id="nestedatt--tools--agent_toolset_20260401--configs--bash--permission_policy--auto"></a>
### Nested Schema for `tools.agent_toolset_20260401.configs.bash.permission_policy.auto`




<a id="nestedatt--tools--agent_toolset_20260401--configs--edit"></a>
### Nested Schema for `tools.agent_toolset_20260401.configs.edit`

Optional:

- `enabled` (Boolean) Whether this tool is enabled and available to Claude. Overrides the default_config setting.
- `permission_policy` (Attributes) Permission policy for this tool. Controls whether tool calls are auto-approved or require confirmation. (see [below for nested schema](#nestedatt--tools--agent_toolset_20260401--configs--edit--permission_policy))

<a id="nestedatt--tools--agent_toolset_20260401--configs--edit--permission_policy"></a>
### Nested Schema for `tools.agent_toolset_20260401.configs.edit.permission_policy`

Optional:

- `always_allow` (Attributes) (see [below for nested schema](#nestedatt--tools--agent_toolset_20260401--configs--edit--permission_policy--always_allow))
- `always_ask` (Attributes) (see [below for nested schema](#nestedatt--tools--agent_toolset_20260401--configs--edit--permission_policy--always_ask))
- `auto` (Attributes) (see [below for nested schema](#nestedatt--tools--agent_toolset_20260401--configs--edit--permission_policy--auto))

<a id="nestedatt--tools--agent_toolset_20260401--configs--edit--permission_policy--always_allow"></a>
### Nested Schema for `tools.agent_toolset_20260401.configs.edit.permission_policy.always_allow`


<a id="nestedatt--tools--agent_toolset_20260401--configs--edit--permission_policy--always_ask"></a>
### Nested Schema for `tools.agent_toolset_20260401.configs.edit.permission_policy.always_ask`


<a id="nestedatt--tools--agent_toolset_20260401--configs--edit--permission_policy--auto"></a>
### Nested Schema for `tools.agent_toolset_20260401.configs.edit.permission_policy.auto`




<a id="nestedatt--tools--agent_toolset_20260401--configs--glob"></a>
### Nested Schema for `tools.agent_toolset_20260401.configs.glob`

Optional:

- `enabled` (Boolean) Whether this tool is enabled and available to Claude. Overrides the default_config setting.
- `permission_policy` (Attributes) Permission policy for this tool. Controls whether tool calls are auto-approved or require confirmation. (see [below for nested schema](#nestedatt--tools--agent_toolset_20260401--configs--glob--permission_policy))

<a id="nestedatt--tools--agent_toolset_20260401--configs--glob--permission_policy"></a>
### Nested Schema for `tools.agent_toolset_20260401.configs.glob.permission_policy`

Optional:

- `always_allow` (Attributes) (see [below for nested schema](#nestedatt--tools--agent_toolset_20260401--configs--glob--permission_policy--always_allow))
- `always_ask` (Attributes) (see [below for nested schema](#nestedatt--tools--agent_toolset_20260401--configs--glob--permission_policy--always_ask))
- `auto` (Attributes) (see [below for nested schema](#nestedatt--tools--agent_toolset_20260401--configs--glob--permission_policy--auto))

<a id="nestedatt--tools--agent_toolset_20260401--configs--glob--permission_policy--always_allow"></a>
### Nested Schema for `tools.agent_toolset_20260401.configs.glob.permission_policy.always_allow`


<a id="nestedatt--tools--agent_toolset_20260401--configs--glob--permission_policy--always_ask"></a>
### Nested Schema for `tools.agent_toolset_20260401.configs.glob.permission_policy.always_ask`


<a id="nestedatt--tools--agent_toolset_20260401--configs--glob--permission_policy--auto"></a>
### Nested Schema for `tools.agent_toolset_20260401.configs.glob.permission_policy.auto`




<a id="nestedatt--tools--agent_toolset_20260401--configs--grep"></a>
### Nested Schema for `tools.agent_toolset_20260401.configs.grep`

Optional:

- `enabled` (Boolean) Whether this tool is enabled and available to Claude. Overrides the default_config setting.
- `permission_policy` (Attributes) Permission policy for this tool. Controls whether tool calls are auto-approved or require confirmation. (see [below for nested schema](#nestedatt--tools--agent_toolset_20260401--configs--grep--permission_policy))

<a id="nestedatt--tools--agent_toolset_20260401--configs--grep--permission_policy"></a>
### Nested Schema for `tools.agent_toolset_20260401.configs.grep.permission_policy`

Optional:

- `always_allow` (Attributes) (see [below for nested schema](#nestedatt--tools--agent_toolset_20260401--configs--grep--permission_policy--always_allow))
- `always_ask` (Attributes) (see [below for nested schema](#nestedatt--tools--agent_toolset_20260401--configs--grep--permission_policy--always_ask))
- `auto` (Attributes) (see [below for nested schema](#nestedatt--tools--agent_toolset_20260401--configs--grep--permission_policy--auto))

<a id="nestedatt--tools--agent_toolset_20260401--configs--grep--permission_policy--always_allow"></a>
### Nested Schema for `tools.agent_toolset_20260401.configs.grep.permission_policy.always_allow`


<a id="nestedatt--tools--agent_toolset_20260401--configs--grep--permission_policy--always_ask"></a>
### Nested Schema for `tools.agent_toolset_20260401.configs.grep.permission_policy.always_ask`


<a id="nestedatt--tools--agent_toolset_20260401--configs--grep--permission_policy--auto"></a>
### Nested Schema for `tools.agent_toolset_20260401.configs.grep.permission_policy.auto`




<a id="nestedatt--tools--agent_toolset_20260401--configs--read"></a>
### Nested Schema for `tools.agent_toolset_20260401.configs.read`

Optional:

- `enabled` (Boolean) Whether this tool is enabled and available to Claude. Overrides the default_config setting.
- `permission_policy` (Attributes) Permission policy for this tool. Controls whether tool calls are auto-approved or require confirmation. (see [below for nested schema](#nestedatt--tools--agent_toolset_20260401--configs--read--permission_policy))

<a id="nestedatt--tools--agent_toolset_20260401--configs--read--permission_policy"></a>
### Nested Schema for `tools.agent_toolset_20260401.configs.read.permission_policy`

Optional:

- `always_allow` (Attributes) (see [below for nested schema](#nestedatt--tools--agent_toolset_20260401--configs--read--permission_policy--always_allow))
- `always_ask` (Attributes) (see [below for nested schema](#nestedatt--tools--agent_toolset_20260401--configs--read--permission_policy--always_ask))
- `auto` (Attributes) (see [below for nested schema](#nestedatt--tools--agent_toolset_20260401--configs--read--permission_policy--auto))

<a id="nestedatt--tools--agent_toolset_20260401--configs--read--permission_policy--always_allow"></a>
### Nested Schema for `tools.agent_toolset_20260401.configs.read.permission_policy.always_allow`


<a id="nestedatt--tools--agent_toolset_20260401--configs--read--permission_policy--always_ask"></a>
### Nested Schema for `tools.agent_toolset_20260401.configs.read.permission_policy.always_ask`


<a id="nestedatt--tools--agent_toolset_20260401--configs--read--permission_policy--auto"></a>
### Nested Schema for `tools.agent_toolset_20260401.configs.read.permission_policy.auto`




<a id="nestedatt--tools--agent_toolset_20260401--configs--web_fetch"></a>
### Nested Schema for `tools.agent_toolset_20260401.configs.web_fetch`

Optional:

- `allowed_domains` (List of String) Only fetch URLs whose host is one of these domains or a subdomain of one. Each entry is a plain hostname like "docs.example.com" (no scheme, port, or path). At most 64 entries; an empty list is rejected (omit the field instead). Cannot be combined with blocked_domains.
- `blocked_domains` (List of String) Never fetch URLs whose host is one of these domains or a subdomain of one. Each entry is a plain hostname like "ads.example.com" (no scheme, port, or path). At most 64 entries; an empty list is rejected (omit the field instead). Cannot be combined with allowed_domains.
- `enabled` (Boolean) Whether this tool is enabled and available to Claude. Overrides the default_config setting.
- `max_content_tokens` (Number) Maximum number of tokens of fetched text content to include in context per call. Does not apply to binary content such as PDFs.
- `permission_policy` (Attributes) Permission policy for this tool. Controls whether tool calls are auto-approved or require confirmation. (see [below for nested schema](#nestedatt--tools--agent_toolset_20260401--configs--web_fetch--permission_policy))
- `url_sources` (Attributes) Which sources contribute URLs the tool may fetch. Omit to allow every source. (see [below for nested schema](#nestedatt--tools--agent_toolset_20260401--configs--web_fetch--url_sources))

<a id="nestedatt--tools--agent_toolset_20260401--configs--web_fetch--permission_policy"></a>
### Nested Schema for `tools.agent_toolset_20260401.configs.web_fetch.permission_policy`

Optional:

- `always_allow` (Attributes) (see [below for nested schema](#nestedatt--tools--agent_toolset_20260401--configs--web_fetch--permission_policy--always_allow))
- `always_ask` (Attributes) (see [below for nested schema](#nestedatt--tools--agent_toolset_20260401--configs--web_fetch--permission_policy--always_ask))
- `auto` (Attributes) (see [below for nested schema](#nestedatt--tools--agent_toolset_20260401--configs--web_fetch--permission_policy--auto))

<a id="nestedatt--tools--agent_toolset_20260401--configs--web_fetch--permission_policy--always_allow"></a>
### Nested Schema for `tools.agent_toolset_20260401.configs.web_fetch.permission_policy.always_allow`


<a id="nestedatt--tools--agent_toolset_20260401--configs--web_fetch--permission_policy--always_ask"></a>
### Nested Schema for `tools.agent_toolset_20260401.configs.web_fetch.permission_policy.always_ask`


<a id="nestedatt--tools--agent_toolset_20260401--configs--web_fetch--permission_policy--auto"></a>
### Nested Schema for `tools.agent_toolset_20260401.configs.web_fetch.permission_policy.auto`



<a id="nestedatt--tools--agent_toolset_20260401--configs--web_fetch--url_sources"></a>
### Nested Schema for `tools.agent_toolset_20260401.configs.web_fetch.url_sources`

Optional:

- `client_tool_results` (Attributes) Which custom tools' results contribute URLs that may be fetched: "all" (the default), "none", or an only or except list. Each name in a list must be a custom tool in the same tools array. (see [below for nested schema](#nestedatt--tools--agent_toolset_20260401--configs--web_fetch--url_sources--client_tool_results))
- `server_tool_results` (Attributes) Which of the web_search and web_fetch tools' results contribute URLs that may be fetched: "all" (the default), "none", or an only or except list. Each name in a list must be "web_search" or "web_fetch". (see [below for nested schema](#nestedatt--tools--agent_toolset_20260401--configs--web_fetch--url_sources--server_tool_results))
- `user_input` (Attributes) Whether URLs in the text of user messages may be fetched: "all" (the default) or "none". (see [below for nested schema](#nestedatt--tools--agent_toolset_20260401--configs--web_fetch--url_sources--user_input))

<a id="nestedatt--tools--agent_toolset_20260401--configs--web_fetch--url_sources--client_tool_results"></a>
### Nested Schema for `tools.agent_toolset_20260401.configs.web_fetch.url_sources.client_tool_results`

Optional:

- `all` (Attributes) (see [below for nested schema](#nestedatt--tools--agent_toolset_20260401--configs--web_fetch--url_sources--client_tool_results--all))
- `except` (Attributes) (see [below for nested schema](#nestedatt--tools--agent_toolset_20260401--configs--web_fetch--url_sources--client_tool_results--except))
- `none` (Attributes) (see [below for nested schema](#nestedatt--tools--agent_toolset_20260401--configs--web_fetch--url_sources--client_tool_results--none))
- `only` (Attributes) (see [below for nested schema](#nestedatt--tools--agent_toolset_20260401--configs--web_fetch--url_sources--client_tool_results--only))

<a id="nestedatt--tools--agent_toolset_20260401--configs--web_fetch--url_sources--client_tool_results--all"></a>
### Nested Schema for `tools.agent_toolset_20260401.configs.web_fetch.url_sources.client_tool_results.all`


<a id="nestedatt--tools--agent_toolset_20260401--configs--web_fetch--url_sources--client_tool_results--except"></a>
### Nested Schema for `tools.agent_toolset_20260401.configs.web_fetch.url_sources.client_tool_results.except`

Optional:

- `tools` (Attributes List) The tools whose results do not contribute. Between 1 and 128 entries, each with a different name. An empty list is rejected; use "all" to leave out no tool's results. (see [below for nested schema](#nestedatt--tools--agent_toolset_20260401--configs--web_fetch--url_sources--client_tool_results--except--tools))

<a id="nestedatt--tools--agent_toolset_20260401--configs--web_fetch--url_sources--client_tool_results--except--tools"></a>
### Nested Schema for `tools.agent_toolset_20260401.configs.web_fetch.url_sources.client_tool_results.except.tools`

Required:

- `name` (String) Name of the tool. Compared exactly, so upper and lower case letters are different.



<a id="nestedatt--tools--agent_toolset_20260401--configs--web_fetch--url_sources--client_tool_results--none"></a>
### Nested Schema for `tools.agent_toolset_20260401.configs.web_fetch.url_sources.client_tool_results.none`


<a id="nestedatt--tools--agent_toolset_20260401--configs--web_fetch--url_sources--client_tool_results--only"></a>
### Nested Schema for `tools.agent_toolset_20260401.configs.web_fetch.url_sources.client_tool_results.only`

Optional:

- `tools` (Attributes List) The tools whose results contribute. Between 1 and 128 entries, each with a different name. An empty list is rejected; use "none" to allow no tool's results. (see [below for nested schema](#nestedatt--tools--agent_toolset_20260401--configs--web_fetch--url_sources--client_tool_results--only--tools))

<a id="nestedatt--tools--agent_toolset_20260401--configs--web_fetch--url_sources--client_tool_results--only--tools"></a>
### Nested Schema for `tools.agent_toolset_20260401.configs.web_fetch.url_sources.client_tool_results.only.tools`

Required:

- `name` (String) Name of the tool. Compared exactly, so upper and lower case letters are different.




<a id="nestedatt--tools--agent_toolset_20260401--configs--web_fetch--url_sources--server_tool_results"></a>
### Nested Schema for `tools.agent_toolset_20260401.configs.web_fetch.url_sources.server_tool_results`

Optional:

- `all` (Attributes) (see [below for nested schema](#nestedatt--tools--agent_toolset_20260401--configs--web_fetch--url_sources--server_tool_results--all))
- `except` (Attributes) (see [below for nested schema](#nestedatt--tools--agent_toolset_20260401--configs--web_fetch--url_sources--server_tool_results--except))
- `none` (Attributes) (see [below for nested schema](#nestedatt--tools--agent_toolset_20260401--configs--web_fetch--url_sources--server_tool_results--none))
- `only` (Attributes) (see [below for nested schema](#nestedatt--tools--agent_toolset_20260401--configs--web_fetch--url_sources--server_tool_results--only))

<a id="nestedatt--tools--agent_toolset_20260401--configs--web_fetch--url_sources--server_tool_results--all"></a>
### Nested Schema for `tools.agent_toolset_20260401.configs.web_fetch.url_sources.server_tool_results.all`


<a id="nestedatt--tools--agent_toolset_20260401--configs--web_fetch--url_sources--server_tool_results--except"></a>
### Nested Schema for `tools.agent_toolset_20260401.configs.web_fetch.url_sources.server_tool_results.except`

Optional:

- `tools` (Attributes List) The tools whose results do not contribute. Between 1 and 128 entries, each with a different name. An empty list is rejected; use "all" to leave out no tool's results. (see [below for nested schema](#nestedatt--tools--agent_toolset_20260401--configs--web_fetch--url_sources--server_tool_results--except--tools))

<a id="nestedatt--tools--agent_toolset_20260401--configs--web_fetch--url_sources--server_tool_results--except--tools"></a>
### Nested Schema for `tools.agent_toolset_20260401.configs.web_fetch.url_sources.server_tool_results.except.tools`

Required:

- `name` (String) Name of the tool. Compared exactly, so upper and lower case letters are different.



<a id="nestedatt--tools--agent_toolset_20260401--configs--web_fetch--url_sources--server_tool_results--none"></a>
### Nested Schema for `tools.agent_toolset_20260401.configs.web_fetch.url_sources.server_tool_results.none`


<a id="nestedatt--tools--agent_toolset_20260401--configs--web_fetch--url_sources--server_tool_results--only"></a>
### Nested Schema for `tools.agent_toolset_20260401.configs.web_fetch.url_sources.server_tool_results.only`

Optional:

- `tools` (Attributes List) The tools whose results contribute. Between 1 and 128 entries, each with a different name. An empty list is rejected; use "none" to allow no tool's results. (see [below for nested schema](#nestedatt--tools--agent_toolset_20260401--configs--web_fetch--url_sources--server_tool_results--only--tools))

<a id="nestedatt--tools--agent_toolset_20260401--configs--web_fetch--url_sources--server_tool_results--only--tools"></a>
### Nested Schema for `tools.agent_toolset_20260401.configs.web_fetch.url_sources.server_tool_results.only.tools`

Required:

- `name` (String) Name of the tool. Compared exactly, so upper and lower case letters are different.




<a id="nestedatt--tools--agent_toolset_20260401--configs--web_fetch--url_sources--user_input"></a>
### Nested Schema for `tools.agent_toolset_20260401.configs.web_fetch.url_sources.user_input`

Optional:

- `all` (Attributes) (see [below for nested schema](#nestedatt--tools--agent_toolset_20260401--configs--web_fetch--url_sources--user_input--all))
- `none` (Attributes) (see [below for nested schema](#nestedatt--tools--agent_toolset_20260401--configs--web_fetch--url_sources--user_input--none))

<a id="nestedatt--tools--agent_toolset_20260401--configs--web_fetch--url_sources--user_input--all"></a>
### Nested Schema for `tools.agent_toolset_20260401.configs.web_fetch.url_sources.user_input.all`


<a id="nestedatt--tools--agent_toolset_20260401--configs--web_fetch--url_sources--user_input--none"></a>
### Nested Schema for `tools.agent_toolset_20260401.configs.web_fetch.url_sources.user_input.none`





<a id="nestedatt--tools--agent_toolset_20260401--configs--web_search"></a>
### Nested Schema for `tools.agent_toolset_20260401.configs.web_search`

Optional:

- `allowed_domains` (List of String) Only return search results whose host is one of these domains or a subdomain of one. Each entry is a plain hostname like "docs.example.com" (no scheme or port; an optional path suffix is accepted). At most 64 entries; an empty list is rejected (omit the field instead). Cannot be combined with blocked_domains.
- `blocked_domains` (List of String) Never return search results whose host is one of these domains or a subdomain of one. Each entry is a plain hostname like "ads.example.com" (no scheme or port; an optional path suffix is accepted). At most 64 entries; an empty list is rejected (omit the field instead). Cannot be combined with allowed_domains.
- `enabled` (Boolean) Whether this tool is enabled and available to Claude. Overrides the default_config setting.
- `permission_policy` (Attributes) Permission policy for this tool. Controls whether tool calls are auto-approved or require confirmation. (see [below for nested schema](#nestedatt--tools--agent_toolset_20260401--configs--web_search--permission_policy))
- `user_location` (Attributes) Approximate user location for search result localization. (see [below for nested schema](#nestedatt--tools--agent_toolset_20260401--configs--web_search--user_location))

<a id="nestedatt--tools--agent_toolset_20260401--configs--web_search--permission_policy"></a>
### Nested Schema for `tools.agent_toolset_20260401.configs.web_search.permission_policy`

Optional:

- `always_allow` (Attributes) (see [below for nested schema](#nestedatt--tools--agent_toolset_20260401--configs--web_search--permission_policy--always_allow))
- `always_ask` (Attributes) (see [below for nested schema](#nestedatt--tools--agent_toolset_20260401--configs--web_search--permission_policy--always_ask))
- `auto` (Attributes) (see [below for nested schema](#nestedatt--tools--agent_toolset_20260401--configs--web_search--permission_policy--auto))

<a id="nestedatt--tools--agent_toolset_20260401--configs--web_search--permission_policy--always_allow"></a>
### Nested Schema for `tools.agent_toolset_20260401.configs.web_search.permission_policy.always_allow`


<a id="nestedatt--tools--agent_toolset_20260401--configs--web_search--permission_policy--always_ask"></a>
### Nested Schema for `tools.agent_toolset_20260401.configs.web_search.permission_policy.always_ask`


<a id="nestedatt--tools--agent_toolset_20260401--configs--web_search--permission_policy--auto"></a>
### Nested Schema for `tools.agent_toolset_20260401.configs.web_search.permission_policy.auto`



<a id="nestedatt--tools--agent_toolset_20260401--configs--web_search--user_location"></a>
### Nested Schema for `tools.agent_toolset_20260401.configs.web_search.user_location`

Optional:

- `city` (String) City name.
- `country` (String) Two-letter ISO 3166-1 country code, uppercase.
- `region` (String) Region or state name.
- `timezone` (String) IANA timezone identifier, e.g. "America/Los_Angeles".



<a id="nestedatt--tools--agent_toolset_20260401--configs--write"></a>
### Nested Schema for `tools.agent_toolset_20260401.configs.write`

Optional:

- `enabled` (Boolean) Whether this tool is enabled and available to Claude. Overrides the default_config setting.
- `permission_policy` (Attributes) Permission policy for this tool. Controls whether tool calls are auto-approved or require confirmation. (see [below for nested schema](#nestedatt--tools--agent_toolset_20260401--configs--write--permission_policy))

<a id="nestedatt--tools--agent_toolset_20260401--configs--write--permission_policy"></a>
### Nested Schema for `tools.agent_toolset_20260401.configs.write.permission_policy`

Optional:

- `always_allow` (Attributes) (see [below for nested schema](#nestedatt--tools--agent_toolset_20260401--configs--write--permission_policy--always_allow))
- `always_ask` (Attributes) (see [below for nested schema](#nestedatt--tools--agent_toolset_20260401--configs--write--permission_policy--always_ask))
- `auto` (Attributes) (see [below for nested schema](#nestedatt--tools--agent_toolset_20260401--configs--write--permission_policy--auto))

<a id="nestedatt--tools--agent_toolset_20260401--configs--write--permission_policy--always_allow"></a>
### Nested Schema for `tools.agent_toolset_20260401.configs.write.permission_policy.always_allow`


<a id="nestedatt--tools--agent_toolset_20260401--configs--write--permission_policy--always_ask"></a>
### Nested Schema for `tools.agent_toolset_20260401.configs.write.permission_policy.always_ask`


<a id="nestedatt--tools--agent_toolset_20260401--configs--write--permission_policy--auto"></a>
### Nested Schema for `tools.agent_toolset_20260401.configs.write.permission_policy.auto`





<a id="nestedatt--tools--agent_toolset_20260401--default_config"></a>
### Nested Schema for `tools.agent_toolset_20260401.default_config`

Optional:

- `enabled` (Boolean) Whether tools are enabled and available to Claude by default. Defaults to true if not specified.
Removing it from the configuration keeps the current value, but editing or moving the list entry can reset it.
- `permission_policy` (Attributes) Default permission policy for tools. Controls whether tool calls are auto-approved or require confirmation. (see [below for nested schema](#nestedatt--tools--agent_toolset_20260401--default_config--permission_policy))

<a id="nestedatt--tools--agent_toolset_20260401--default_config--permission_policy"></a>
### Nested Schema for `tools.agent_toolset_20260401.default_config.permission_policy`

Optional:

- `always_allow` (Attributes) (see [below for nested schema](#nestedatt--tools--agent_toolset_20260401--default_config--permission_policy--always_allow))
- `always_ask` (Attributes) (see [below for nested schema](#nestedatt--tools--agent_toolset_20260401--default_config--permission_policy--always_ask))
- `auto` (Attributes) (see [below for nested schema](#nestedatt--tools--agent_toolset_20260401--default_config--permission_policy--auto))

<a id="nestedatt--tools--agent_toolset_20260401--default_config--permission_policy--always_allow"></a>
### Nested Schema for `tools.agent_toolset_20260401.default_config.permission_policy.always_allow`


<a id="nestedatt--tools--agent_toolset_20260401--default_config--permission_policy--always_ask"></a>
### Nested Schema for `tools.agent_toolset_20260401.default_config.permission_policy.always_ask`


<a id="nestedatt--tools--agent_toolset_20260401--default_config--permission_policy--auto"></a>
### Nested Schema for `tools.agent_toolset_20260401.default_config.permission_policy.auto`





<a id="nestedatt--tools--custom"></a>
### Nested Schema for `tools.custom`

Optional:

- `description` (String) Description of what the tool does, shown to the agent to help it decide when to use the tool.
- `input_schema` (String) JSON Schema defining the expected input parameters for the tool.
- `name` (String) Unique name for the tool. 1-128 characters; letters, digits, underscores, and hyphens.
- `permission_policy` (Attributes) Permission policy for this tool, evaluated by the server for each call. The decision is in `evaluated_permission` on the call's `agent.custom_tool_use` event. On allow the client runs the tool and sends `user.custom_tool_result`. On ask the client first answers with `user.tool_confirmation` naming the event id and, if it allowed the call, runs the tool and sends `user.custom_tool_result` for the same id. On deny the client does not run the tool: the server closes the call with an error result itself, any result the client sends for that id has no effect, and the agent continues. Defaults to always_allow.

Removing it resets it to the default, except on Amazon Bedrock. There, removing it keeps the current value, but editing or moving the list entry can reset it. (see [below for nested schema](#nestedatt--tools--custom--permission_policy))

<a id="nestedatt--tools--custom--permission_policy"></a>
### Nested Schema for `tools.custom.permission_policy`

Optional:

- `always_allow` (Attributes) (see [below for nested schema](#nestedatt--tools--custom--permission_policy--always_allow))
- `always_ask` (Attributes) (see [below for nested schema](#nestedatt--tools--custom--permission_policy--always_ask))
- `auto` (Attributes) (see [below for nested schema](#nestedatt--tools--custom--permission_policy--auto))

<a id="nestedatt--tools--custom--permission_policy--always_allow"></a>
### Nested Schema for `tools.custom.permission_policy.always_allow`


<a id="nestedatt--tools--custom--permission_policy--always_ask"></a>
### Nested Schema for `tools.custom.permission_policy.always_ask`


<a id="nestedatt--tools--custom--permission_policy--auto"></a>
### Nested Schema for `tools.custom.permission_policy.auto`




<a id="nestedatt--tools--mcp_toolset"></a>
### Nested Schema for `tools.mcp_toolset`

Optional:

- `configs` (Attributes List) Per-tool configuration overrides. (see [below for nested schema](#nestedatt--tools--mcp_toolset--configs))
- `default_config` (Attributes) Default configuration for all tools from this server. (see [below for nested schema](#nestedatt--tools--mcp_toolset--default_config))
- `mcp_server_name` (String) Name of the MCP server. Must match a server name from the mcp_servers array. 1-255 characters.

<a id="nestedatt--tools--mcp_toolset--configs"></a>
### Nested Schema for `tools.mcp_toolset.configs`

Required:

- `name` (String) Name of the MCP tool to configure. 1-128 characters.

Optional:

- `enabled` (Boolean) Whether this tool is enabled. Overrides the `default_config` setting.
- `permission_policy` (Attributes) Permission policy for this tool. Overrides the `default_config` setting. (see [below for nested schema](#nestedatt--tools--mcp_toolset--configs--permission_policy))

<a id="nestedatt--tools--mcp_toolset--configs--permission_policy"></a>
### Nested Schema for `tools.mcp_toolset.configs.permission_policy`

Optional:

- `always_allow` (Attributes) (see [below for nested schema](#nestedatt--tools--mcp_toolset--configs--permission_policy--always_allow))
- `always_ask` (Attributes) (see [below for nested schema](#nestedatt--tools--mcp_toolset--configs--permission_policy--always_ask))
- `auto` (Attributes) (see [below for nested schema](#nestedatt--tools--mcp_toolset--configs--permission_policy--auto))

<a id="nestedatt--tools--mcp_toolset--configs--permission_policy--always_allow"></a>
### Nested Schema for `tools.mcp_toolset.configs.permission_policy.always_allow`


<a id="nestedatt--tools--mcp_toolset--configs--permission_policy--always_ask"></a>
### Nested Schema for `tools.mcp_toolset.configs.permission_policy.always_ask`


<a id="nestedatt--tools--mcp_toolset--configs--permission_policy--auto"></a>
### Nested Schema for `tools.mcp_toolset.configs.permission_policy.auto`




<a id="nestedatt--tools--mcp_toolset--default_config"></a>
### Nested Schema for `tools.mcp_toolset.default_config`

Optional:

- `enabled` (Boolean) Whether tools are enabled by default. Defaults to true if not specified.
Removing it from the configuration keeps the current value, but editing or moving the list entry can reset it.
- `permission_policy` (Attributes) Default permission policy for tools from this server. (see [below for nested schema](#nestedatt--tools--mcp_toolset--default_config--permission_policy))

<a id="nestedatt--tools--mcp_toolset--default_config--permission_policy"></a>
### Nested Schema for `tools.mcp_toolset.default_config.permission_policy`

Optional:

- `always_allow` (Attributes) (see [below for nested schema](#nestedatt--tools--mcp_toolset--default_config--permission_policy--always_allow))
- `always_ask` (Attributes) (see [below for nested schema](#nestedatt--tools--mcp_toolset--default_config--permission_policy--always_ask))
- `auto` (Attributes) (see [below for nested schema](#nestedatt--tools--mcp_toolset--default_config--permission_policy--auto))

<a id="nestedatt--tools--mcp_toolset--default_config--permission_policy--always_allow"></a>
### Nested Schema for `tools.mcp_toolset.default_config.permission_policy.always_allow`


<a id="nestedatt--tools--mcp_toolset--default_config--permission_policy--always_ask"></a>
### Nested Schema for `tools.mcp_toolset.default_config.permission_policy.always_ask`


<a id="nestedatt--tools--mcp_toolset--default_config--permission_policy--auto"></a>
### Nested Schema for `tools.mcp_toolset.default_config.permission_policy.auto`





<a id="nestedatt--tools--memory_toolset_20261030"></a>
### Nested Schema for `tools.memory_toolset_20261030`

Optional:

- `configs` (Attributes List) Per-tool configuration overrides. Null is treated as an empty array. (see [below for nested schema](#nestedatt--tools--memory_toolset_20261030--configs))
- `default_config` (Attributes) Default configuration applied to all tools in this set. Defaults: `enabled` true, `permission_policy` `always_allow`.
Removing it from the configuration keeps the current value, but editing or moving the list entry can reset it. (see [below for nested schema](#nestedatt--tools--memory_toolset_20261030--default_config))

<a id="nestedatt--tools--memory_toolset_20261030--configs"></a>
### Nested Schema for `tools.memory_toolset_20261030.configs`

Required:

- `name` (String) The memory tool this entry configures. At most one entry per tool.
Available values: "memory_list", "memory_read", "memory_search", "memory_write", "memory_str_replace", "memory_append", "memory_delete".

Optional:

- `enabled` (Boolean) Whether this tool is enabled and available to Claude. Overrides the default_config setting.
- `permission_policy` (Attributes) Permission policy for this tool. Overrides the default_config setting. (see [below for nested schema](#nestedatt--tools--memory_toolset_20261030--configs--permission_policy))
- `type` (String) Optional. Must equal `name`.
Available values: "memory_list", "memory_read", "memory_search", "memory_write", "memory_str_replace", "memory_append", "memory_delete".

<a id="nestedatt--tools--memory_toolset_20261030--configs--permission_policy"></a>
### Nested Schema for `tools.memory_toolset_20261030.configs.permission_policy`

Optional:

- `always_allow` (Attributes) (see [below for nested schema](#nestedatt--tools--memory_toolset_20261030--configs--permission_policy--always_allow))
- `always_ask` (Attributes) (see [below for nested schema](#nestedatt--tools--memory_toolset_20261030--configs--permission_policy--always_ask))
- `auto` (Attributes) (see [below for nested schema](#nestedatt--tools--memory_toolset_20261030--configs--permission_policy--auto))

<a id="nestedatt--tools--memory_toolset_20261030--configs--permission_policy--always_allow"></a>
### Nested Schema for `tools.memory_toolset_20261030.configs.permission_policy.always_allow`


<a id="nestedatt--tools--memory_toolset_20261030--configs--permission_policy--always_ask"></a>
### Nested Schema for `tools.memory_toolset_20261030.configs.permission_policy.always_ask`


<a id="nestedatt--tools--memory_toolset_20261030--configs--permission_policy--auto"></a>
### Nested Schema for `tools.memory_toolset_20261030.configs.permission_policy.auto`




<a id="nestedatt--tools--memory_toolset_20261030--default_config"></a>
### Nested Schema for `tools.memory_toolset_20261030.default_config`

Optional:

- `enabled` (Boolean) Whether tools are enabled and available to Claude by default. Defaults to true if not specified.
Removing it from the configuration keeps the current value, but editing or moving the list entry can reset it.
- `permission_policy` (Attributes) Default permission policy for tools. Controls whether tool calls are auto-approved or require confirmation. (see [below for nested schema](#nestedatt--tools--memory_toolset_20261030--default_config--permission_policy))

<a id="nestedatt--tools--memory_toolset_20261030--default_config--permission_policy"></a>
### Nested Schema for `tools.memory_toolset_20261030.default_config.permission_policy`

Optional:

- `always_allow` (Attributes) (see [below for nested schema](#nestedatt--tools--memory_toolset_20261030--default_config--permission_policy--always_allow))
- `always_ask` (Attributes) (see [below for nested schema](#nestedatt--tools--memory_toolset_20261030--default_config--permission_policy--always_ask))
- `auto` (Attributes) (see [below for nested schema](#nestedatt--tools--memory_toolset_20261030--default_config--permission_policy--auto))

<a id="nestedatt--tools--memory_toolset_20261030--default_config--permission_policy--always_allow"></a>
### Nested Schema for `tools.memory_toolset_20261030.default_config.permission_policy.always_allow`


<a id="nestedatt--tools--memory_toolset_20261030--default_config--permission_policy--always_ask"></a>
### Nested Schema for `tools.memory_toolset_20261030.default_config.permission_policy.always_ask`


<a id="nestedatt--tools--memory_toolset_20261030--default_config--permission_policy--auto"></a>
### Nested Schema for `tools.memory_toolset_20261030.default_config.permission_policy.auto`






<a id="nestedatt--created_by"></a>
### Nested Schema for `created_by`

Read-Only:

- `iam_user_actor` (Attributes) (see [below for nested schema](#nestedatt--created_by--iam_user_actor))
- `person_actor` (Attributes) (see [below for nested schema](#nestedatt--created_by--person_actor))
- `role_actor` (Attributes) (see [below for nested schema](#nestedatt--created_by--role_actor))
- `root_user_actor` (Attributes) (see [below for nested schema](#nestedatt--created_by--root_user_actor))

<a id="nestedatt--created_by--iam_user_actor"></a>
### Nested Schema for `created_by.iam_user_actor`

Read-Only:

- `arn` (String) The IAM user's ARN at the time of the request. Renaming the user changes its ARN and not its ID.
- `iam_user_id` (String) The IAM user's unique ID.


<a id="nestedatt--created_by--person_actor"></a>
### Nested Schema for `created_by.person_actor`

Read-Only:

- `issuer` (String) The person's identity provider.
- `subject` (String) The person's subject at that identity provider.


<a id="nestedatt--created_by--role_actor"></a>
### Nested Schema for `created_by.role_actor`

Read-Only:

- `arn` (String) The IAM role's ARN.
- `role_id` (String) The IAM role's unique ID.


<a id="nestedatt--created_by--root_user_actor"></a>
### Nested Schema for `created_by.root_user_actor`

Read-Only:

- `arn` (String) The root user's ARN.

## Import

Import is supported using the following syntax:

The [`terraform import` command](https://developer.hashicorp.com/terraform/cli/commands/import) can be used, for example:

```shell
terraform import anthropic_beta_bedrock_agent.example_beta_bedrock_agent '<agent_id>'
```
