---
# generated by https://github.com/hashicorp/terraform-plugin-docs
page_title: "anthropic_beta_bedrock_memory Resource - Anthropic"
subcategory: ""
description: |-
  A text document at a path inside a memory store.
  content is null when the response uses view=basic. content_size_bytes and content_sha256 are always set, so you can detect changes without fetching the content. To retrieve, update, or delete a memory, pass its ID, which stays the same when its path changes.
  See the memory guide https://platform.claude.com/docs/en/managed-agents/memory#view-and-edit-memories to learn more about working with memories.
---

# anthropic_beta_bedrock_memory (Resource)

A text document at a path inside a memory store.

`content` is `null` when the response uses `view=basic`. `content_size_bytes` and `content_sha256` are always set, so you can detect changes without fetching the content. To retrieve, update, or delete a memory, pass its ID, which stays the same when its path changes.

See the [memory guide](https://platform.claude.com/docs/en/managed-agents/memory#view-and-edit-memories) to learn more about working with memories.

## Example Usage

```terraform
resource "anthropic_beta_bedrock_memory" "example_beta_bedrock_memory" {
  memory_store_id = anthropic_beta_bedrock_memory_store.example_beta_bedrock_memory_store.id
  content         = "Prefers short answers, with dates in ISO 8601 format."
  path            = "/preferences/formatting.md"
}
```

<!-- schema generated by tfplugindocs -->
## Schema

### Required

- `content` (String) The UTF-8 text content of the new memory. Pass `""` to create an empty memory.

The maximum size is 100 kB (102,400 bytes).
- `memory_store_id` (String) The ID of the memory store to create the memory in (`memstore_...`).
Cannot be updated in place: changing it replaces (destroys and re-creates) the resource.
- `path` (String) The path of the new memory, such as `/projects/foo/notes.md`. Paths are case-sensitive.

A path starts with `/` and has 1 to 20 segments. A segment can't be empty and can't be `.` or `..`. A path can't contain control characters, format characters, or the line and paragraph separators U+2028 and U+2029. It must be in Unicode Normalization Form C and at most 1,024 bytes long.

### Optional

- `betas` (List of String) Values to send in the `anthropic-beta` header, in addition to `managed-agents-2026-04-01` (always sent) and the provider's `betas`. Changing only this list updates the resource in place. If the API stops accepting a value, correct the list and run `terraform apply -refresh=false`.
- `precondition` (Attributes) The condition that the memory must meet for the update to apply. Omit it to update unconditionally.

If the condition fails, the request fails with HTTP status 409. (see [below for nested schema](#nestedatt--precondition))

### Read-Only

- `content_sha256` (String) Lowercase hex SHA-256 digest of the UTF-8 `content` bytes (64 characters). The server applies no normalization, so clients can compute the same hash locally for staleness checks and as the value for a `content_sha256` precondition on update. Always populated, regardless of `view`.
- `content_size_bytes` (Number) The size of the memory's `content` in UTF-8 bytes. It is set regardless of `view`.
- `created_at` (String) When this memory was created, in RFC 3339 format.
- `id` (String) The unique ID of the memory (`mem_...`). It stays the same when the memory's path changes.

To retrieve, update, or delete the memory, pass this ID.
- `memory_version_id` (String) The ID of the memory version that holds the memory's current content (`memver_...`).

Memory versions don't have a flag that marks the latest one. Compare their IDs with this field instead.

See the [memory guide](https://platform.claude.com/docs/en/managed-agents/memory#audit-memory-changes) to learn more about memory versions.
- `updated_at` (String) When the memory was last changed, in RFC 3339.

To find out who made the change, look at `created_by` on the memory version that `memory_version_id` references.

<a id="nestedatt--precondition"></a>
### Nested Schema for `precondition`

Required:

- `content_sha256` (Attributes) (see [below for nested schema](#nestedatt--precondition--content_sha256))

<a id="nestedatt--precondition--content_sha256"></a>
### Nested Schema for `precondition.content_sha256`

Optional:

- `content_sha256` (String) Expected `content_sha256` of the stored memory (64 lowercase hexadecimal characters). Typically the `content_sha256` returned by a prior read or list call. Because the server applies no content normalization, clients can also compute this locally as the SHA-256 of the UTF-8 content bytes.

## Import

Import is supported using the following syntax:

The [`terraform import` command](https://developer.hashicorp.com/terraform/cli/commands/import) can be used, for example:

```shell
terraform import anthropic_beta_bedrock_memory.example_beta_bedrock_memory '<memory_store_id>/<memory_id>'
```
