---
# generated by https://github.com/hashicorp/terraform-plugin-docs
page_title: "anthropic_beta_bedrock_memory_store Resource - Anthropic"
subcategory: ""
description: |-
  A memory_store on Amazon Bedrock: a named container for agent memories. Attach a store to a session via resources[].
---

# anthropic_beta_bedrock_memory_store (Resource)

A `memory_store` on Amazon Bedrock: a named container for agent memories. Attach a store to a session via `resources[]`.

## Example Usage

```terraform
resource "anthropic_beta_bedrock_memory_store" "example_beta_bedrock_memory_store" {
  name        = "User Preferences"
  description = "Per-user preferences and project context."
}
```

<!-- schema generated by tfplugindocs -->
## Schema

### Required

- `name` (String) The name of the memory store, 1 to 255 characters long, without control characters. Names don't have to be unique. Shown to the agent in sessions that attach the store.

### Optional

- `backend` (Attributes) Where the store's memories are kept. Omitted and null mean `{"type": "managed"}`. Can't be changed after create.
Cannot be updated in place: configuring a different value replaces (destroys and re-creates) the resource. (see [below for nested schema](#nestedatt--backend))
- `betas` (List of String) Values to send in the `anthropic-beta` header, in addition to `managed-agents-2026-04-01` (always sent) and the provider's `betas`. Changing only this list updates the resource in place. If the API stops accepting a value, correct the list and run `terraform apply -refresh=false`.
- `deletion_protection` (Boolean) Whether Terraform refuses to destroy or replace the memory store, which deletes it. Defaults to `true`. To destroy or replace it, set this to `false` and apply that change first.
- `description` (String) Free-text description of what the store contains, up to 1,024 characters. Shown to the agent in sessions that attach the store, so word it to be useful to the agent.
- `metadata` (Map of String) Key-value pairs for your own use. At most 16 pairs, keys up to 64 characters, values up to 512 characters.

### Read-Only

- `archived_at` (String) When the memory store was archived. Null if it hasn't been.
- `created_at` (String) When the memory store was created.
- `created_by` (Attributes) The caller that created the memory store. Null when no creator was recorded. (see [below for nested schema](#nestedatt--created_by))
- `id` (String) The unique ID of the memory store (`memstore_...`). Use it to attach the store to a session.
- `resource_arn` (String) ARN of the memory store itself, not of an IAM role. It never changes. Null for a store that was created without one.
- `updated_at` (String) When the memory store was last changed. Archiving the store sets it too, the first time only.

<a id="nestedatt--backend"></a>
### Nested Schema for `backend`

Required:

- `managed` (Attributes) (see [below for nested schema](#nestedatt--backend--managed))

<a id="nestedatt--backend--managed"></a>
### Nested Schema for `backend.managed`



<a id="nestedatt--created_by"></a>
### Nested Schema for `created_by`

Read-Only:

- `iam_user_actor` (Attributes) (see [below for nested schema](#nestedatt--created_by--iam_user_actor))
- `person_actor` (Attributes) (see [below for nested schema](#nestedatt--created_by--person_actor))
- `role_actor` (Attributes) (see [below for nested schema](#nestedatt--created_by--role_actor))
- `root_user_actor` (Attributes) (see [below for nested schema](#nestedatt--created_by--root_user_actor))

<a id="nestedatt--created_by--iam_user_actor"></a>
### Nested Schema for `created_by.iam_user_actor`

Read-Only:

- `arn` (String) The IAM user's ARN at the time of the request. Renaming the user changes its ARN and not its ID.
- `iam_user_id` (String) The IAM user's unique ID.


<a id="nestedatt--created_by--person_actor"></a>
### Nested Schema for `created_by.person_actor`

Read-Only:

- `issuer` (String) The person's identity provider.
- `subject` (String) The person's subject at that identity provider.


<a id="nestedatt--created_by--role_actor"></a>
### Nested Schema for `created_by.role_actor`

Read-Only:

- `arn` (String) The IAM role's ARN.
- `role_id` (String) The IAM role's unique ID.


<a id="nestedatt--created_by--root_user_actor"></a>
### Nested Schema for `created_by.root_user_actor`

Read-Only:

- `arn` (String) The root user's ARN.

## Import

Import is supported using the following syntax:

The [`terraform import` command](https://developer.hashicorp.com/terraform/cli/commands/import) can be used, for example:

```shell
terraform import anthropic_beta_bedrock_memory_store.example_beta_bedrock_memory_store '<memory_store_id>'
```
