---
# generated by https://github.com/hashicorp/terraform-plugin-docs
page_title: "anthropic_beta_claude_tag_bundle_target Resource - Anthropic"
subcategory: ""
description: |-
  One Bundle attached to one Slack channel or one Slack workspace. More types of target can be added.
---

# anthropic_beta_claude_tag_bundle_target (Resource)

One Bundle attached to one Slack channel or one Slack workspace. More types of target can be added.

## Example Usage

```terraform
resource "anthropic_beta_claude_tag_bundle_target" "example_beta_claude_tag_bundle_target" {
  bundle_id        = "capp_011CZkZjLP1cWxj5EtMmdgbq"
  slack_channel_id = "slch_01SvpyRQK3nN6eH9uhRA7n1q"
  type             = "slack_channel"
}
```

<!-- schema generated by tfplugindocs -->
## Schema

### Required

- `bundle_id` (String) The Bundle's identifier, starting with `capp_`.
Cannot be updated in place: changing it replaces (destroys and re-creates) the resource.
- `type` (String) Available values: "slack_channel", "slack_workspace".
Cannot be updated in place: changing it replaces (destroys and re-creates) the resource.

### Optional

- `betas` (List of String) Values to send in the `anthropic-beta` header, in addition to `experimental-claude-tag-2026-10-21` (always sent) and the provider's `betas`. Changing only this list updates the resource in place. If the API stops accepting a value, correct the list and run `terraform apply -refresh=false`.
- `slack_channel_id` (String) The identifier of the Slack channel to attach the Bundle to, starting with `slch_`. It is the channel object's `id`, not Slack's `channel_id`.
Cannot be updated in place: changing it replaces (destroys and re-creates) the resource.
- `slack_workspace_id` (String) The identifier of the Slack workspace to attach the Bundle to, starting with `slws_`.
Cannot be updated in place: changing it replaces (destroys and re-creates) the resource.

### Read-Only

- `created_at` (String) Time the Bundle was attached.
- `id` (String) The Bundle Target's identifier. Starts with `btgt_`. No two Bundle Targets have the same one, and the same Bundle and target always give the same one, also after a detach and a new attach. It is opaque.

## Import

Import is supported using the following syntax:

The [`terraform import` command](https://developer.hashicorp.com/terraform/cli/commands/import) can be used, for example:

```shell
terraform import anthropic_beta_claude_tag_bundle_target.example_beta_claude_tag_bundle_target '<bundle_id>/<target_id>'
```
