---
# generated by https://github.com/hashicorp/terraform-plugin-docs
page_title: "anthropic_beta_claude_tag_slack_channel Resource - Anthropic"
subcategory: ""
description: |-
  A Slack channel set up for Claude Tag, with the settings it stores or, with include_inherited, the settings that apply in it.
  If the channel is already set up, this resource takes it over. The first apply clears the stored enabled, instructions, model, environment_id and guest_policy that settings leaves out, and the plan does not list them. A cleared setting is inherited, and its old value cannot be restored. Clearing enabled can turn Claude on in a channel where it was off, or off in a channel where it was on, so set enabled to the value you want. Clearing a guest_policy of restrict can let Claude answer in the channel while a Slack guest is in it. reply_mode keeps its current value when settings leaves it out. To see what is stored first, import the channel and run a plan. To keep a setting, add it to settings. The API can refuse to clear guest_policy, and refuses to clear an environment_id that names a restricted runner pool. The apply then fails and changes nothing, so add the stored value to settings. Destroying the resource removes the channel from Claude Tag, with the sessions and memory it had before. Before you destroy or replace it, apply deletion_protection = false, and enabled = false too if Claude is on in the channel.
---

# anthropic_beta_claude_tag_slack_channel (Resource)

A Slack channel set up for Claude Tag, with the settings it stores or, with `include_inherited`, the settings that apply in it.

If the channel is already set up, this resource takes it over. The first apply clears the stored `enabled`, `instructions`, `model`, `environment_id` and `guest_policy` that `settings` leaves out, and the plan does not list them. A cleared setting is inherited, and its old value cannot be restored. Clearing `enabled` can turn Claude on in a channel where it was off, or off in a channel where it was on, so set `enabled` to the value you want. Clearing a `guest_policy` of `restrict` can let Claude answer in the channel while a Slack guest is in it. `reply_mode` keeps its current value when `settings` leaves it out. To see what is stored first, import the channel and run a plan. To keep a setting, add it to `settings`. The API can refuse to clear `guest_policy`, and refuses to clear an `environment_id` that names a restricted runner pool. The apply then fails and changes nothing, so add the stored value to `settings`. Destroying the resource removes the channel from Claude Tag, with the sessions and memory it had before. Before you destroy or replace it, apply `deletion_protection = false`, and `enabled = false` too if Claude is on in the channel.

## Example Usage

```terraform
resource "anthropic_beta_claude_tag_slack_channel" "example_beta_claude_tag_slack_channel" {
  slack = {
    channel_id   = "C0456EFGH"
    workspace_id = "T0123ABCD"
  }
  settings = {
    enabled      = true
    instructions = "Keep replies short."
  }
}
```

<!-- schema generated by tfplugindocs -->
## Schema

### Required

- `settings` (Attributes) The channel's own settings. If you leave out `enabled`, `instructions`, `model`, `environment_id` or `guest_policy`, Terraform clears it, so it is inherited. The first apply does this too, and a cleared setting cannot be restored. To see what is stored first, import the channel and run a plan. `reply_mode` keeps its current value when you leave it out. (see [below for nested schema](#nestedatt--settings))
- `slack` (Attributes) Slack's own identifiers for the channel to set up. The organization must own the workspace.
Cannot be updated in place: changing it replaces (destroys and re-creates) the resource. (see [below for nested schema](#nestedatt--slack))

### Optional

- `betas` (List of String) Values to send in the `anthropic-beta` header, in addition to `experimental-claude-tag-2026-10-21` (always sent) and the provider's `betas`. Changing only this list updates the resource in place. If the API stops accepting a value, correct the list and run `terraform apply -refresh=false`.
- `deletion_protection` (Boolean) Whether Terraform refuses to destroy or replace the Claude Tag Slack channel, which deletes it. Defaults to `true`. To destroy or replace it, set this to `false` and apply that change first.

### Read-Only

- `created_at` (String) Time the channel was set up, by whichever route. It does not change for as long as `id` does not.
- `id` (String) The channel's identifier. Starts with `slch_`. It does not change for as long as the channel is set up, with one exception: a channel that is not configured can get a new one. A channel that is removed and set up again also has a new one. The old one keeps returning 404; look the channel up by its Slack identifiers for the new one.
- `sources` (Attributes) For each setting, the settings level its value in `settings` comes from. (see [below for nested schema](#nestedatt--sources))
- `updated_at` (String) Time Claude Tag's record of the channel last changed. It moves on every change to a setting, and can also move when something no response holds changes, so a later value says to read the channel again, not that a setting changed. Attaching or detaching a Bundle does not by itself move it.

<a id="nestedatt--settings"></a>
### Nested Schema for `settings`

Optional:

- `enabled` (Boolean) Whether Claude is on. `true` on a channel turns Claude on in it even when its workspace stores `false`. Null clears it.

In Terraform, if you leave `enabled` out of the configuration or remove it, Terraform clears the stored value, so it is inherited. Claude is on when nothing sets `enabled`, so clearing a stored `false` can turn Claude on. To keep Claude off, set `enabled = false`.
- `environment_id` (String) The environment Claude's sessions run in: the identifier of an active environment of the organization, starting with `env_`, or of a self-hosted runner pool of the organization that every member may use, starting with `ccpool_`. Null clears it.
- `guest_policy` (Attributes) What Claude does in a channel while a Slack guest is in it. Null clears it. (see [below for nested schema](#nestedatt--settings--guest_policy))
- `instructions` (String) Instructions for Claude, up to 8,192 characters after leading and trailing white space is trimmed. Null or blank text clears them.
- `model` (String) The model Claude uses: the identifier of a model, or the name of a model line, that the organization is entitled to for Claude Tag. Null clears it.
- `reply_mode` (Attributes) How Claude takes part in the channel: `automatic`, `mention_only`, `always_awake` or `thread`. Only a channel takes one: an update of a workspace that sends a value is refused, and one that sends null changes nothing. Null never clears it: sent to a channel that stores none it changes nothing, and sent to a channel that stores one it is refused, because a stored reply mode can be changed but never cleared; a caller that wants Claude's default behavior sends `automatic`. (see [below for nested schema](#nestedatt--settings--reply_mode))

<a id="nestedatt--settings--guest_policy"></a>
### Nested Schema for `settings.guest_policy`

Optional:

- `allow` (Attributes) (see [below for nested schema](#nestedatt--settings--guest_policy--allow))
- `channel_only` (Attributes) (see [below for nested schema](#nestedatt--settings--guest_policy--channel_only))
- `restrict` (Attributes) (see [below for nested schema](#nestedatt--settings--guest_policy--restrict))

<a id="nestedatt--settings--guest_policy--allow"></a>
### Nested Schema for `settings.guest_policy.allow`


<a id="nestedatt--settings--guest_policy--channel_only"></a>
### Nested Schema for `settings.guest_policy.channel_only`


<a id="nestedatt--settings--guest_policy--restrict"></a>
### Nested Schema for `settings.guest_policy.restrict`



<a id="nestedatt--settings--reply_mode"></a>
### Nested Schema for `settings.reply_mode`

Optional:

- `always_awake` (Attributes) (see [below for nested schema](#nestedatt--settings--reply_mode--always_awake))
- `automatic` (Attributes) (see [below for nested schema](#nestedatt--settings--reply_mode--automatic))
- `mention_only` (Attributes) (see [below for nested schema](#nestedatt--settings--reply_mode--mention_only))
- `thread` (Attributes) (see [below for nested schema](#nestedatt--settings--reply_mode--thread))

<a id="nestedatt--settings--reply_mode--always_awake"></a>
### Nested Schema for `settings.reply_mode.always_awake`


<a id="nestedatt--settings--reply_mode--automatic"></a>
### Nested Schema for `settings.reply_mode.automatic`


<a id="nestedatt--settings--reply_mode--mention_only"></a>
### Nested Schema for `settings.reply_mode.mention_only`


<a id="nestedatt--settings--reply_mode--thread"></a>
### Nested Schema for `settings.reply_mode.thread`




<a id="nestedatt--slack"></a>
### Nested Schema for `slack`

Required:

- `channel_id` (String) Slack's identifier for the channel, starting with `C` or `G`, such as `C0456EFGH`.
- `workspace_id` (String) Slack's identifier for the workspace the channel is in, starting with `T`, such as `T0123ABCD`.


<a id="nestedatt--sources"></a>
### Nested Schema for `sources`

Read-Only:

- `enabled` (Attributes) The settings level `enabled` comes from. (see [below for nested schema](#nestedatt--sources--enabled))
- `environment_id` (Attributes) The settings level `environment_id` comes from. (see [below for nested schema](#nestedatt--sources--environment_id))
- `guest_policy` (Attributes) The settings level `guest_policy` comes from. (see [below for nested schema](#nestedatt--sources--guest_policy))
- `instructions` (Attributes List) Every settings level that contributes text to `instructions`, broadest first, in the order their text is joined. Empty when none does. (see [below for nested schema](#nestedatt--sources--instructions))
- `model` (Attributes) The settings level `model` comes from. (see [below for nested schema](#nestedatt--sources--model))
- `reply_mode` (Attributes) The settings level `reply_mode` comes from: the channel when it stores one. With `include_inherited=true` and no stored mode it is `default`. (see [below for nested schema](#nestedatt--sources--reply_mode))

<a id="nestedatt--sources--enabled"></a>
### Nested Schema for `sources.enabled`

Read-Only:

- `default` (Attributes) (see [below for nested schema](#nestedatt--sources--enabled--default))
- `slack_channel` (Attributes) (see [below for nested schema](#nestedatt--sources--enabled--slack_channel))
- `slack_default` (Attributes) (see [below for nested schema](#nestedatt--sources--enabled--slack_default))
- `slack_grid_channel` (Attributes) (see [below for nested schema](#nestedatt--sources--enabled--slack_grid_channel))
- `slack_parent_channel` (Attributes) (see [below for nested schema](#nestedatt--sources--enabled--slack_parent_channel))
- `slack_workspace` (Attributes) (see [below for nested schema](#nestedatt--sources--enabled--slack_workspace))

<a id="nestedatt--sources--enabled--default"></a>
### Nested Schema for `sources.enabled.default`


<a id="nestedatt--sources--enabled--slack_channel"></a>
### Nested Schema for `sources.enabled.slack_channel`

Read-Only:

- `slack_channel_id` (String) The channel's identifier, starting with `slch_`.


<a id="nestedatt--sources--enabled--slack_default"></a>
### Nested Schema for `sources.enabled.slack_default`


<a id="nestedatt--sources--enabled--slack_grid_channel"></a>
### Nested Schema for `sources.enabled.slack_grid_channel`

Read-Only:

- `slack` (Attributes) Slack's own identifiers for the channel under that other workspace. (see [below for nested schema](#nestedatt--sources--enabled--slack_grid_channel--slack))

<a id="nestedatt--sources--enabled--slack_grid_channel--slack"></a>
### Nested Schema for `sources.enabled.slack_grid_channel.slack`

Read-Only:

- `channel_id` (String) Slack's identifier for the channel, starting with `C` or `G`, such as `C0456EFGH`.
- `workspace_id` (String) Slack's identifier for the workspace the channel is in, starting with `T`, such as `T0123ABCD`.



<a id="nestedatt--sources--enabled--slack_parent_channel"></a>
### Nested Schema for `sources.enabled.slack_parent_channel`

Read-Only:

- `slack_channel_id` (String) The parent channel's identifier, starting with `slch_`.


<a id="nestedatt--sources--enabled--slack_workspace"></a>
### Nested Schema for `sources.enabled.slack_workspace`

Read-Only:

- `slack_workspace_id` (String) The workspace's identifier, starting with `slws_`.



<a id="nestedatt--sources--environment_id"></a>
### Nested Schema for `sources.environment_id`

Read-Only:

- `default` (Attributes) (see [below for nested schema](#nestedatt--sources--environment_id--default))
- `slack_channel` (Attributes) (see [below for nested schema](#nestedatt--sources--environment_id--slack_channel))
- `slack_default` (Attributes) (see [below for nested schema](#nestedatt--sources--environment_id--slack_default))
- `slack_grid_channel` (Attributes) (see [below for nested schema](#nestedatt--sources--environment_id--slack_grid_channel))
- `slack_parent_channel` (Attributes) (see [below for nested schema](#nestedatt--sources--environment_id--slack_parent_channel))
- `slack_workspace` (Attributes) (see [below for nested schema](#nestedatt--sources--environment_id--slack_workspace))

<a id="nestedatt--sources--environment_id--default"></a>
### Nested Schema for `sources.environment_id.default`


<a id="nestedatt--sources--environment_id--slack_channel"></a>
### Nested Schema for `sources.environment_id.slack_channel`

Read-Only:

- `slack_channel_id` (String) The channel's identifier, starting with `slch_`.


<a id="nestedatt--sources--environment_id--slack_default"></a>
### Nested Schema for `sources.environment_id.slack_default`


<a id="nestedatt--sources--environment_id--slack_grid_channel"></a>
### Nested Schema for `sources.environment_id.slack_grid_channel`

Read-Only:

- `slack` (Attributes) Slack's own identifiers for the channel under that other workspace. (see [below for nested schema](#nestedatt--sources--environment_id--slack_grid_channel--slack))

<a id="nestedatt--sources--environment_id--slack_grid_channel--slack"></a>
### Nested Schema for `sources.environment_id.slack_grid_channel.slack`

Read-Only:

- `channel_id` (String) Slack's identifier for the channel, starting with `C` or `G`, such as `C0456EFGH`.
- `workspace_id` (String) Slack's identifier for the workspace the channel is in, starting with `T`, such as `T0123ABCD`.



<a id="nestedatt--sources--environment_id--slack_parent_channel"></a>
### Nested Schema for `sources.environment_id.slack_parent_channel`

Read-Only:

- `slack_channel_id` (String) The parent channel's identifier, starting with `slch_`.


<a id="nestedatt--sources--environment_id--slack_workspace"></a>
### Nested Schema for `sources.environment_id.slack_workspace`

Read-Only:

- `slack_workspace_id` (String) The workspace's identifier, starting with `slws_`.



<a id="nestedatt--sources--guest_policy"></a>
### Nested Schema for `sources.guest_policy`

Read-Only:

- `default` (Attributes) (see [below for nested schema](#nestedatt--sources--guest_policy--default))
- `slack_channel` (Attributes) (see [below for nested schema](#nestedatt--sources--guest_policy--slack_channel))
- `slack_default` (Attributes) (see [below for nested schema](#nestedatt--sources--guest_policy--slack_default))
- `slack_grid_channel` (Attributes) (see [below for nested schema](#nestedatt--sources--guest_policy--slack_grid_channel))
- `slack_parent_channel` (Attributes) (see [below for nested schema](#nestedatt--sources--guest_policy--slack_parent_channel))
- `slack_workspace` (Attributes) (see [below for nested schema](#nestedatt--sources--guest_policy--slack_workspace))

<a id="nestedatt--sources--guest_policy--default"></a>
### Nested Schema for `sources.guest_policy.default`


<a id="nestedatt--sources--guest_policy--slack_channel"></a>
### Nested Schema for `sources.guest_policy.slack_channel`

Read-Only:

- `slack_channel_id` (String) The channel's identifier, starting with `slch_`.


<a id="nestedatt--sources--guest_policy--slack_default"></a>
### Nested Schema for `sources.guest_policy.slack_default`


<a id="nestedatt--sources--guest_policy--slack_grid_channel"></a>
### Nested Schema for `sources.guest_policy.slack_grid_channel`

Read-Only:

- `slack` (Attributes) Slack's own identifiers for the channel under that other workspace. (see [below for nested schema](#nestedatt--sources--guest_policy--slack_grid_channel--slack))

<a id="nestedatt--sources--guest_policy--slack_grid_channel--slack"></a>
### Nested Schema for `sources.guest_policy.slack_grid_channel.slack`

Read-Only:

- `channel_id` (String) Slack's identifier for the channel, starting with `C` or `G`, such as `C0456EFGH`.
- `workspace_id` (String) Slack's identifier for the workspace the channel is in, starting with `T`, such as `T0123ABCD`.



<a id="nestedatt--sources--guest_policy--slack_parent_channel"></a>
### Nested Schema for `sources.guest_policy.slack_parent_channel`

Read-Only:

- `slack_channel_id` (String) The parent channel's identifier, starting with `slch_`.


<a id="nestedatt--sources--guest_policy--slack_workspace"></a>
### Nested Schema for `sources.guest_policy.slack_workspace`

Read-Only:

- `slack_workspace_id` (String) The workspace's identifier, starting with `slws_`.



<a id="nestedatt--sources--instructions"></a>
### Nested Schema for `sources.instructions`

Read-Only:

- `default` (Attributes) (see [below for nested schema](#nestedatt--sources--instructions--default))
- `slack_channel` (Attributes) (see [below for nested schema](#nestedatt--sources--instructions--slack_channel))
- `slack_default` (Attributes) (see [below for nested schema](#nestedatt--sources--instructions--slack_default))
- `slack_grid_channel` (Attributes) (see [below for nested schema](#nestedatt--sources--instructions--slack_grid_channel))
- `slack_parent_channel` (Attributes) (see [below for nested schema](#nestedatt--sources--instructions--slack_parent_channel))
- `slack_workspace` (Attributes) (see [below for nested schema](#nestedatt--sources--instructions--slack_workspace))

<a id="nestedatt--sources--instructions--default"></a>
### Nested Schema for `sources.instructions.default`


<a id="nestedatt--sources--instructions--slack_channel"></a>
### Nested Schema for `sources.instructions.slack_channel`

Read-Only:

- `slack_channel_id` (String) The channel's identifier, starting with `slch_`.


<a id="nestedatt--sources--instructions--slack_default"></a>
### Nested Schema for `sources.instructions.slack_default`


<a id="nestedatt--sources--instructions--slack_grid_channel"></a>
### Nested Schema for `sources.instructions.slack_grid_channel`

Read-Only:

- `slack` (Attributes) Slack's own identifiers for the channel under that other workspace. (see [below for nested schema](#nestedatt--sources--instructions--slack_grid_channel--slack))

<a id="nestedatt--sources--instructions--slack_grid_channel--slack"></a>
### Nested Schema for `sources.instructions.slack_grid_channel.slack`

Read-Only:

- `channel_id` (String) Slack's identifier for the channel, starting with `C` or `G`, such as `C0456EFGH`.
- `workspace_id` (String) Slack's identifier for the workspace the channel is in, starting with `T`, such as `T0123ABCD`.



<a id="nestedatt--sources--instructions--slack_parent_channel"></a>
### Nested Schema for `sources.instructions.slack_parent_channel`

Read-Only:

- `slack_channel_id` (String) The parent channel's identifier, starting with `slch_`.


<a id="nestedatt--sources--instructions--slack_workspace"></a>
### Nested Schema for `sources.instructions.slack_workspace`

Read-Only:

- `slack_workspace_id` (String) The workspace's identifier, starting with `slws_`.



<a id="nestedatt--sources--model"></a>
### Nested Schema for `sources.model`

Read-Only:

- `default` (Attributes) (see [below for nested schema](#nestedatt--sources--model--default))
- `slack_channel` (Attributes) (see [below for nested schema](#nestedatt--sources--model--slack_channel))
- `slack_default` (Attributes) (see [below for nested schema](#nestedatt--sources--model--slack_default))
- `slack_grid_channel` (Attributes) (see [below for nested schema](#nestedatt--sources--model--slack_grid_channel))
- `slack_parent_channel` (Attributes) (see [below for nested schema](#nestedatt--sources--model--slack_parent_channel))
- `slack_workspace` (Attributes) (see [below for nested schema](#nestedatt--sources--model--slack_workspace))

<a id="nestedatt--sources--model--default"></a>
### Nested Schema for `sources.model.default`


<a id="nestedatt--sources--model--slack_channel"></a>
### Nested Schema for `sources.model.slack_channel`

Read-Only:

- `slack_channel_id` (String) The channel's identifier, starting with `slch_`.


<a id="nestedatt--sources--model--slack_default"></a>
### Nested Schema for `sources.model.slack_default`


<a id="nestedatt--sources--model--slack_grid_channel"></a>
### Nested Schema for `sources.model.slack_grid_channel`

Read-Only:

- `slack` (Attributes) Slack's own identifiers for the channel under that other workspace. (see [below for nested schema](#nestedatt--sources--model--slack_grid_channel--slack))

<a id="nestedatt--sources--model--slack_grid_channel--slack"></a>
### Nested Schema for `sources.model.slack_grid_channel.slack`

Read-Only:

- `channel_id` (String) Slack's identifier for the channel, starting with `C` or `G`, such as `C0456EFGH`.
- `workspace_id` (String) Slack's identifier for the workspace the channel is in, starting with `T`, such as `T0123ABCD`.



<a id="nestedatt--sources--model--slack_parent_channel"></a>
### Nested Schema for `sources.model.slack_parent_channel`

Read-Only:

- `slack_channel_id` (String) The parent channel's identifier, starting with `slch_`.


<a id="nestedatt--sources--model--slack_workspace"></a>
### Nested Schema for `sources.model.slack_workspace`

Read-Only:

- `slack_workspace_id` (String) The workspace's identifier, starting with `slws_`.



<a id="nestedatt--sources--reply_mode"></a>
### Nested Schema for `sources.reply_mode`

Read-Only:

- `default` (Attributes) (see [below for nested schema](#nestedatt--sources--reply_mode--default))
- `slack_channel` (Attributes) (see [below for nested schema](#nestedatt--sources--reply_mode--slack_channel))
- `slack_default` (Attributes) (see [below for nested schema](#nestedatt--sources--reply_mode--slack_default))
- `slack_grid_channel` (Attributes) (see [below for nested schema](#nestedatt--sources--reply_mode--slack_grid_channel))
- `slack_parent_channel` (Attributes) (see [below for nested schema](#nestedatt--sources--reply_mode--slack_parent_channel))
- `slack_workspace` (Attributes) (see [below for nested schema](#nestedatt--sources--reply_mode--slack_workspace))

<a id="nestedatt--sources--reply_mode--default"></a>
### Nested Schema for `sources.reply_mode.default`


<a id="nestedatt--sources--reply_mode--slack_channel"></a>
### Nested Schema for `sources.reply_mode.slack_channel`

Read-Only:

- `slack_channel_id` (String) The channel's identifier, starting with `slch_`.


<a id="nestedatt--sources--reply_mode--slack_default"></a>
### Nested Schema for `sources.reply_mode.slack_default`


<a id="nestedatt--sources--reply_mode--slack_grid_channel"></a>
### Nested Schema for `sources.reply_mode.slack_grid_channel`

Read-Only:

- `slack` (Attributes) Slack's own identifiers for the channel under that other workspace. (see [below for nested schema](#nestedatt--sources--reply_mode--slack_grid_channel--slack))

<a id="nestedatt--sources--reply_mode--slack_grid_channel--slack"></a>
### Nested Schema for `sources.reply_mode.slack_grid_channel.slack`

Read-Only:

- `channel_id` (String) Slack's identifier for the channel, starting with `C` or `G`, such as `C0456EFGH`.
- `workspace_id` (String) Slack's identifier for the workspace the channel is in, starting with `T`, such as `T0123ABCD`.



<a id="nestedatt--sources--reply_mode--slack_parent_channel"></a>
### Nested Schema for `sources.reply_mode.slack_parent_channel`

Read-Only:

- `slack_channel_id` (String) The parent channel's identifier, starting with `slch_`.


<a id="nestedatt--sources--reply_mode--slack_workspace"></a>
### Nested Schema for `sources.reply_mode.slack_workspace`

Read-Only:

- `slack_workspace_id` (String) The workspace's identifier, starting with `slws_`.

## Import

Import is supported using the following syntax:

The [`terraform import` command](https://developer.hashicorp.com/terraform/cli/commands/import) can be used, for example:

```shell
terraform import anthropic_beta_claude_tag_slack_channel.example_beta_claude_tag_slack_channel '<id>'
```
