---
# generated by https://github.com/hashicorp/terraform-plugin-docs
page_title: "anthropic_beta_claude_tag_slack_workspace Resource - Anthropic"
subcategory: ""
description: |-
  A Slack workspace the organization has connected, itself or through its Slack Enterprise Grid, with the settings it stores or, with include_inherited, the settings that apply in it.
  A Slack workspace can already store settings, for example from claude.ai. The first apply clears the stored enabled, instructions, model, environment_id and guest_policy that settings leaves out, and the plan does not list them. A cleared setting is inherited, and its old value cannot be restored. Clearing enabled can turn Claude on in a workspace where it was off, or off in a workspace where it was on, so set enabled to the value you want. A workspace connected in claude.ai stores enabled = false until Claude Tag is launched there. Clearing it can turn Claude on before that setup has saved a monthly spend limit for Claude Tag, so check the limit in claude.ai, in Settings under Usage. Clearing a guest_policy of restrict can let Claude answer in the workspace's channels while a Slack guest is in them. To see what is stored first, import the workspace and run a plan. To keep a setting, add it to settings. The API can refuse to clear guest_policy, and refuses to clear an environment_id that names a restricted runner pool. The apply then fails and changes nothing, so add the stored value to settings.
  Destroying this resource removes it from the Terraform state but does not change it in the API. To clear the workspace's settings, apply settings = {} before you remove the resource.
---

# anthropic_beta_claude_tag_slack_workspace (Resource)

A Slack workspace the organization has connected, itself or through its Slack Enterprise Grid, with the settings it stores or, with `include_inherited`, the settings that apply in it.

A Slack workspace can already store settings, for example from claude.ai. The first apply clears the stored `enabled`, `instructions`, `model`, `environment_id` and `guest_policy` that `settings` leaves out, and the plan does not list them. A cleared setting is inherited, and its old value cannot be restored. Clearing `enabled` can turn Claude on in a workspace where it was off, or off in a workspace where it was on, so set `enabled` to the value you want. A workspace connected in claude.ai stores `enabled = false` until Claude Tag is launched there. Clearing it can turn Claude on before that setup has saved a monthly spend limit for Claude Tag, so check the limit in claude.ai, in Settings under Usage. Clearing a `guest_policy` of `restrict` can let Claude answer in the workspace's channels while a Slack guest is in them. To see what is stored first, import the workspace and run a plan. To keep a setting, add it to `settings`. The API can refuse to clear `guest_policy`, and refuses to clear an `environment_id` that names a restricted runner pool. The apply then fails and changes nothing, so add the stored value to `settings`.

Destroying this resource removes it from the Terraform state but does not change it in the API. To clear the workspace's settings, apply `settings = {}` before you remove the resource.

## Example Usage

```terraform
resource "anthropic_beta_claude_tag_slack_workspace" "example_beta_claude_tag_slack_workspace" {
  id = "slws_01Hq8TzW5mKc2YbX7vNd4RfJ"
  settings = {
    enabled      = true
    instructions = "Keep replies short."
  }
}
```

<!-- schema generated by tfplugindocs -->
## Schema

### Required

- `id` (String) The workspace's identifier, starting with `slws_`.
- `settings` (Attributes) The workspace's own settings. If you leave a setting out, Terraform clears it, so it is inherited. The first apply does this too, and a cleared setting cannot be restored. To see what is stored first, import the workspace and run a plan. (see [below for nested schema](#nestedatt--settings))

### Optional

- `betas` (List of String) Values to send in the `anthropic-beta` header, in addition to `experimental-claude-tag-2026-10-21` (always sent) and the provider's `betas`. Changing only this list updates the resource in place. If the API stops accepting a value, correct the list and run `terraform apply -refresh=false`.

### Read-Only

- `created_at` (String) Time the workspace was set up, by whichever route. It does not change for as long as `id` does not.
- `slack` (Attributes) Slack's own identifier for the workspace. (see [below for nested schema](#nestedatt--slack))
- `sources` (Attributes) For each setting, the settings level its value in `settings` comes from. (see [below for nested schema](#nestedatt--sources))
- `updated_at` (String) Time Claude Tag's record of the workspace last changed. It moves on every change to a setting, and can also move when something no response holds changes, so a later value says to read the workspace again, not that a setting changed. Attaching or detaching a Bundle does not by itself move it.

<a id="nestedatt--settings"></a>
### Nested Schema for `settings`

Optional:

- `enabled` (Boolean) Whether Claude is on. `true` on a channel turns Claude on in it even when its workspace stores `false`. Null clears it.

In Terraform, if you leave `enabled` out of the configuration or remove it, Terraform clears the stored value, so it is inherited. Claude is on when nothing sets `enabled`, so clearing a stored `false` can turn Claude on. To keep Claude off, set `enabled = false`.
- `environment_id` (String) The environment Claude's sessions run in: the identifier of an active environment of the organization, starting with `env_`, or of a self-hosted runner pool of the organization that every member may use, starting with `ccpool_`. Null clears it.
- `guest_policy` (Attributes) What Claude does in a channel while a Slack guest is in it. Null clears it. (see [below for nested schema](#nestedatt--settings--guest_policy))
- `instructions` (String) Instructions for Claude, up to 8,192 characters after leading and trailing white space is trimmed. Null or blank text clears them.
- `model` (String) The model Claude uses: the identifier of a model, or the name of a model line, that the organization is entitled to for Claude Tag. Null clears it.
- `reply_mode` (Attributes) How Claude takes part in the channel: `automatic`, `mention_only`, `always_awake` or `thread`. Only a channel takes one: an update of a workspace that sends a value is refused, and one that sends null changes nothing. Null never clears it: sent to a channel that stores none it changes nothing, and sent to a channel that stores one it is refused, because a stored reply mode can be changed but never cleared; a caller that wants Claude's default behavior sends `automatic`. (see [below for nested schema](#nestedatt--settings--reply_mode))

<a id="nestedatt--settings--guest_policy"></a>
### Nested Schema for `settings.guest_policy`

Optional:

- `allow` (Attributes) (see [below for nested schema](#nestedatt--settings--guest_policy--allow))
- `channel_only` (Attributes) (see [below for nested schema](#nestedatt--settings--guest_policy--channel_only))
- `restrict` (Attributes) (see [below for nested schema](#nestedatt--settings--guest_policy--restrict))

<a id="nestedatt--settings--guest_policy--allow"></a>
### Nested Schema for `settings.guest_policy.allow`


<a id="nestedatt--settings--guest_policy--channel_only"></a>
### Nested Schema for `settings.guest_policy.channel_only`


<a id="nestedatt--settings--guest_policy--restrict"></a>
### Nested Schema for `settings.guest_policy.restrict`



<a id="nestedatt--settings--reply_mode"></a>
### Nested Schema for `settings.reply_mode`

Optional:

- `always_awake` (Attributes) (see [below for nested schema](#nestedatt--settings--reply_mode--always_awake))
- `automatic` (Attributes) (see [below for nested schema](#nestedatt--settings--reply_mode--automatic))
- `mention_only` (Attributes) (see [below for nested schema](#nestedatt--settings--reply_mode--mention_only))
- `thread` (Attributes) (see [below for nested schema](#nestedatt--settings--reply_mode--thread))

<a id="nestedatt--settings--reply_mode--always_awake"></a>
### Nested Schema for `settings.reply_mode.always_awake`


<a id="nestedatt--settings--reply_mode--automatic"></a>
### Nested Schema for `settings.reply_mode.automatic`


<a id="nestedatt--settings--reply_mode--mention_only"></a>
### Nested Schema for `settings.reply_mode.mention_only`


<a id="nestedatt--settings--reply_mode--thread"></a>
### Nested Schema for `settings.reply_mode.thread`




<a id="nestedatt--slack"></a>
### Nested Schema for `slack`

Read-Only:

- `workspace_id` (String) Slack's identifier for the workspace, starting with `T`, such as `T0123ABCD`.


<a id="nestedatt--sources"></a>
### Nested Schema for `sources`

Read-Only:

- `enabled` (Attributes) The settings level `enabled` comes from. (see [below for nested schema](#nestedatt--sources--enabled))
- `environment_id` (Attributes) The settings level `environment_id` comes from. (see [below for nested schema](#nestedatt--sources--environment_id))
- `guest_policy` (Attributes) The settings level `guest_policy` comes from. (see [below for nested schema](#nestedatt--sources--guest_policy))
- `instructions` (Attributes List) Every settings level that contributes text to `instructions`, broadest first, in the order their text is joined. Empty when none does. (see [below for nested schema](#nestedatt--sources--instructions))
- `model` (Attributes) The settings level `model` comes from. (see [below for nested schema](#nestedatt--sources--model))
- `reply_mode` (Attributes) The settings level `reply_mode` comes from: the channel when it stores one. With `include_inherited=true` and no stored mode it is `default`. (see [below for nested schema](#nestedatt--sources--reply_mode))

<a id="nestedatt--sources--enabled"></a>
### Nested Schema for `sources.enabled`

Read-Only:

- `default` (Attributes) (see [below for nested schema](#nestedatt--sources--enabled--default))
- `slack_channel` (Attributes) (see [below for nested schema](#nestedatt--sources--enabled--slack_channel))
- `slack_default` (Attributes) (see [below for nested schema](#nestedatt--sources--enabled--slack_default))
- `slack_grid_channel` (Attributes) (see [below for nested schema](#nestedatt--sources--enabled--slack_grid_channel))
- `slack_parent_channel` (Attributes) (see [below for nested schema](#nestedatt--sources--enabled--slack_parent_channel))
- `slack_workspace` (Attributes) (see [below for nested schema](#nestedatt--sources--enabled--slack_workspace))

<a id="nestedatt--sources--enabled--default"></a>
### Nested Schema for `sources.enabled.default`


<a id="nestedatt--sources--enabled--slack_channel"></a>
### Nested Schema for `sources.enabled.slack_channel`

Read-Only:

- `slack_channel_id` (String) The channel's identifier, starting with `slch_`.


<a id="nestedatt--sources--enabled--slack_default"></a>
### Nested Schema for `sources.enabled.slack_default`


<a id="nestedatt--sources--enabled--slack_grid_channel"></a>
### Nested Schema for `sources.enabled.slack_grid_channel`

Read-Only:

- `slack` (Attributes) Slack's own identifiers for the channel under that other workspace. (see [below for nested schema](#nestedatt--sources--enabled--slack_grid_channel--slack))

<a id="nestedatt--sources--enabled--slack_grid_channel--slack"></a>
### Nested Schema for `sources.enabled.slack_grid_channel.slack`

Read-Only:

- `channel_id` (String) Slack's identifier for the channel, starting with `C` or `G`, such as `C0456EFGH`.
- `workspace_id` (String) Slack's identifier for the workspace the channel is in, starting with `T`, such as `T0123ABCD`.



<a id="nestedatt--sources--enabled--slack_parent_channel"></a>
### Nested Schema for `sources.enabled.slack_parent_channel`

Read-Only:

- `slack_channel_id` (String) The parent channel's identifier, starting with `slch_`.


<a id="nestedatt--sources--enabled--slack_workspace"></a>
### Nested Schema for `sources.enabled.slack_workspace`

Read-Only:

- `slack_workspace_id` (String) The workspace's identifier, starting with `slws_`.



<a id="nestedatt--sources--environment_id"></a>
### Nested Schema for `sources.environment_id`

Read-Only:

- `default` (Attributes) (see [below for nested schema](#nestedatt--sources--environment_id--default))
- `slack_channel` (Attributes) (see [below for nested schema](#nestedatt--sources--environment_id--slack_channel))
- `slack_default` (Attributes) (see [below for nested schema](#nestedatt--sources--environment_id--slack_default))
- `slack_grid_channel` (Attributes) (see [below for nested schema](#nestedatt--sources--environment_id--slack_grid_channel))
- `slack_parent_channel` (Attributes) (see [below for nested schema](#nestedatt--sources--environment_id--slack_parent_channel))
- `slack_workspace` (Attributes) (see [below for nested schema](#nestedatt--sources--environment_id--slack_workspace))

<a id="nestedatt--sources--environment_id--default"></a>
### Nested Schema for `sources.environment_id.default`


<a id="nestedatt--sources--environment_id--slack_channel"></a>
### Nested Schema for `sources.environment_id.slack_channel`

Read-Only:

- `slack_channel_id` (String) The channel's identifier, starting with `slch_`.


<a id="nestedatt--sources--environment_id--slack_default"></a>
### Nested Schema for `sources.environment_id.slack_default`


<a id="nestedatt--sources--environment_id--slack_grid_channel"></a>
### Nested Schema for `sources.environment_id.slack_grid_channel`

Read-Only:

- `slack` (Attributes) Slack's own identifiers for the channel under that other workspace. (see [below for nested schema](#nestedatt--sources--environment_id--slack_grid_channel--slack))

<a id="nestedatt--sources--environment_id--slack_grid_channel--slack"></a>
### Nested Schema for `sources.environment_id.slack_grid_channel.slack`

Read-Only:

- `channel_id` (String) Slack's identifier for the channel, starting with `C` or `G`, such as `C0456EFGH`.
- `workspace_id` (String) Slack's identifier for the workspace the channel is in, starting with `T`, such as `T0123ABCD`.



<a id="nestedatt--sources--environment_id--slack_parent_channel"></a>
### Nested Schema for `sources.environment_id.slack_parent_channel`

Read-Only:

- `slack_channel_id` (String) The parent channel's identifier, starting with `slch_`.


<a id="nestedatt--sources--environment_id--slack_workspace"></a>
### Nested Schema for `sources.environment_id.slack_workspace`

Read-Only:

- `slack_workspace_id` (String) The workspace's identifier, starting with `slws_`.



<a id="nestedatt--sources--guest_policy"></a>
### Nested Schema for `sources.guest_policy`

Read-Only:

- `default` (Attributes) (see [below for nested schema](#nestedatt--sources--guest_policy--default))
- `slack_channel` (Attributes) (see [below for nested schema](#nestedatt--sources--guest_policy--slack_channel))
- `slack_default` (Attributes) (see [below for nested schema](#nestedatt--sources--guest_policy--slack_default))
- `slack_grid_channel` (Attributes) (see [below for nested schema](#nestedatt--sources--guest_policy--slack_grid_channel))
- `slack_parent_channel` (Attributes) (see [below for nested schema](#nestedatt--sources--guest_policy--slack_parent_channel))
- `slack_workspace` (Attributes) (see [below for nested schema](#nestedatt--sources--guest_policy--slack_workspace))

<a id="nestedatt--sources--guest_policy--default"></a>
### Nested Schema for `sources.guest_policy.default`


<a id="nestedatt--sources--guest_policy--slack_channel"></a>
### Nested Schema for `sources.guest_policy.slack_channel`

Read-Only:

- `slack_channel_id` (String) The channel's identifier, starting with `slch_`.


<a id="nestedatt--sources--guest_policy--slack_default"></a>
### Nested Schema for `sources.guest_policy.slack_default`


<a id="nestedatt--sources--guest_policy--slack_grid_channel"></a>
### Nested Schema for `sources.guest_policy.slack_grid_channel`

Read-Only:

- `slack` (Attributes) Slack's own identifiers for the channel under that other workspace. (see [below for nested schema](#nestedatt--sources--guest_policy--slack_grid_channel--slack))

<a id="nestedatt--sources--guest_policy--slack_grid_channel--slack"></a>
### Nested Schema for `sources.guest_policy.slack_grid_channel.slack`

Read-Only:

- `channel_id` (String) Slack's identifier for the channel, starting with `C` or `G`, such as `C0456EFGH`.
- `workspace_id` (String) Slack's identifier for the workspace the channel is in, starting with `T`, such as `T0123ABCD`.



<a id="nestedatt--sources--guest_policy--slack_parent_channel"></a>
### Nested Schema for `sources.guest_policy.slack_parent_channel`

Read-Only:

- `slack_channel_id` (String) The parent channel's identifier, starting with `slch_`.


<a id="nestedatt--sources--guest_policy--slack_workspace"></a>
### Nested Schema for `sources.guest_policy.slack_workspace`

Read-Only:

- `slack_workspace_id` (String) The workspace's identifier, starting with `slws_`.



<a id="nestedatt--sources--instructions"></a>
### Nested Schema for `sources.instructions`

Read-Only:

- `default` (Attributes) (see [below for nested schema](#nestedatt--sources--instructions--default))
- `slack_channel` (Attributes) (see [below for nested schema](#nestedatt--sources--instructions--slack_channel))
- `slack_default` (Attributes) (see [below for nested schema](#nestedatt--sources--instructions--slack_default))
- `slack_grid_channel` (Attributes) (see [below for nested schema](#nestedatt--sources--instructions--slack_grid_channel))
- `slack_parent_channel` (Attributes) (see [below for nested schema](#nestedatt--sources--instructions--slack_parent_channel))
- `slack_workspace` (Attributes) (see [below for nested schema](#nestedatt--sources--instructions--slack_workspace))

<a id="nestedatt--sources--instructions--default"></a>
### Nested Schema for `sources.instructions.default`


<a id="nestedatt--sources--instructions--slack_channel"></a>
### Nested Schema for `sources.instructions.slack_channel`

Read-Only:

- `slack_channel_id` (String) The channel's identifier, starting with `slch_`.


<a id="nestedatt--sources--instructions--slack_default"></a>
### Nested Schema for `sources.instructions.slack_default`


<a id="nestedatt--sources--instructions--slack_grid_channel"></a>
### Nested Schema for `sources.instructions.slack_grid_channel`

Read-Only:

- `slack` (Attributes) Slack's own identifiers for the channel under that other workspace. (see [below for nested schema](#nestedatt--sources--instructions--slack_grid_channel--slack))

<a id="nestedatt--sources--instructions--slack_grid_channel--slack"></a>
### Nested Schema for `sources.instructions.slack_grid_channel.slack`

Read-Only:

- `channel_id` (String) Slack's identifier for the channel, starting with `C` or `G`, such as `C0456EFGH`.
- `workspace_id` (String) Slack's identifier for the workspace the channel is in, starting with `T`, such as `T0123ABCD`.



<a id="nestedatt--sources--instructions--slack_parent_channel"></a>
### Nested Schema for `sources.instructions.slack_parent_channel`

Read-Only:

- `slack_channel_id` (String) The parent channel's identifier, starting with `slch_`.


<a id="nestedatt--sources--instructions--slack_workspace"></a>
### Nested Schema for `sources.instructions.slack_workspace`

Read-Only:

- `slack_workspace_id` (String) The workspace's identifier, starting with `slws_`.



<a id="nestedatt--sources--model"></a>
### Nested Schema for `sources.model`

Read-Only:

- `default` (Attributes) (see [below for nested schema](#nestedatt--sources--model--default))
- `slack_channel` (Attributes) (see [below for nested schema](#nestedatt--sources--model--slack_channel))
- `slack_default` (Attributes) (see [below for nested schema](#nestedatt--sources--model--slack_default))
- `slack_grid_channel` (Attributes) (see [below for nested schema](#nestedatt--sources--model--slack_grid_channel))
- `slack_parent_channel` (Attributes) (see [below for nested schema](#nestedatt--sources--model--slack_parent_channel))
- `slack_workspace` (Attributes) (see [below for nested schema](#nestedatt--sources--model--slack_workspace))

<a id="nestedatt--sources--model--default"></a>
### Nested Schema for `sources.model.default`


<a id="nestedatt--sources--model--slack_channel"></a>
### Nested Schema for `sources.model.slack_channel`

Read-Only:

- `slack_channel_id` (String) The channel's identifier, starting with `slch_`.


<a id="nestedatt--sources--model--slack_default"></a>
### Nested Schema for `sources.model.slack_default`


<a id="nestedatt--sources--model--slack_grid_channel"></a>
### Nested Schema for `sources.model.slack_grid_channel`

Read-Only:

- `slack` (Attributes) Slack's own identifiers for the channel under that other workspace. (see [below for nested schema](#nestedatt--sources--model--slack_grid_channel--slack))

<a id="nestedatt--sources--model--slack_grid_channel--slack"></a>
### Nested Schema for `sources.model.slack_grid_channel.slack`

Read-Only:

- `channel_id` (String) Slack's identifier for the channel, starting with `C` or `G`, such as `C0456EFGH`.
- `workspace_id` (String) Slack's identifier for the workspace the channel is in, starting with `T`, such as `T0123ABCD`.



<a id="nestedatt--sources--model--slack_parent_channel"></a>
### Nested Schema for `sources.model.slack_parent_channel`

Read-Only:

- `slack_channel_id` (String) The parent channel's identifier, starting with `slch_`.


<a id="nestedatt--sources--model--slack_workspace"></a>
### Nested Schema for `sources.model.slack_workspace`

Read-Only:

- `slack_workspace_id` (String) The workspace's identifier, starting with `slws_`.



<a id="nestedatt--sources--reply_mode"></a>
### Nested Schema for `sources.reply_mode`

Read-Only:

- `default` (Attributes) (see [below for nested schema](#nestedatt--sources--reply_mode--default))
- `slack_channel` (Attributes) (see [below for nested schema](#nestedatt--sources--reply_mode--slack_channel))
- `slack_default` (Attributes) (see [below for nested schema](#nestedatt--sources--reply_mode--slack_default))
- `slack_grid_channel` (Attributes) (see [below for nested schema](#nestedatt--sources--reply_mode--slack_grid_channel))
- `slack_parent_channel` (Attributes) (see [below for nested schema](#nestedatt--sources--reply_mode--slack_parent_channel))
- `slack_workspace` (Attributes) (see [below for nested schema](#nestedatt--sources--reply_mode--slack_workspace))

<a id="nestedatt--sources--reply_mode--default"></a>
### Nested Schema for `sources.reply_mode.default`


<a id="nestedatt--sources--reply_mode--slack_channel"></a>
### Nested Schema for `sources.reply_mode.slack_channel`

Read-Only:

- `slack_channel_id` (String) The channel's identifier, starting with `slch_`.


<a id="nestedatt--sources--reply_mode--slack_default"></a>
### Nested Schema for `sources.reply_mode.slack_default`


<a id="nestedatt--sources--reply_mode--slack_grid_channel"></a>
### Nested Schema for `sources.reply_mode.slack_grid_channel`

Read-Only:

- `slack` (Attributes) Slack's own identifiers for the channel under that other workspace. (see [below for nested schema](#nestedatt--sources--reply_mode--slack_grid_channel--slack))

<a id="nestedatt--sources--reply_mode--slack_grid_channel--slack"></a>
### Nested Schema for `sources.reply_mode.slack_grid_channel.slack`

Read-Only:

- `channel_id` (String) Slack's identifier for the channel, starting with `C` or `G`, such as `C0456EFGH`.
- `workspace_id` (String) Slack's identifier for the workspace the channel is in, starting with `T`, such as `T0123ABCD`.



<a id="nestedatt--sources--reply_mode--slack_parent_channel"></a>
### Nested Schema for `sources.reply_mode.slack_parent_channel`

Read-Only:

- `slack_channel_id` (String) The parent channel's identifier, starting with `slch_`.


<a id="nestedatt--sources--reply_mode--slack_workspace"></a>
### Nested Schema for `sources.reply_mode.slack_workspace`

Read-Only:

- `slack_workspace_id` (String) The workspace's identifier, starting with `slws_`.

## Import

Import is supported using the following syntax:

The [`terraform import` command](https://developer.hashicorp.com/terraform/cli/commands/import) can be used, for example:

```shell
terraform import anthropic_beta_claude_tag_slack_workspace.example_beta_claude_tag_slack_workspace '<id>'
```
