---
# generated by https://github.com/hashicorp/terraform-plugin-docs
page_title: "anthropic_beta_deployment Resource - Anthropic"
subcategory: ""
description: |-
  A deployment is a configured instance of an agent — it binds the agent to everything needed to run it autonomously: an environment, credentials, initial events, and an optional schedule.
  Write-only arguments are never stored in Terraform state or shown in plan output, and setting one needs Terraform 1.11 or later. Terraform cannot see when a write-only value changes, so to send a new value, also change the argument's _wo_version companion.
---

# anthropic_beta_deployment (Resource)

A deployment is a configured instance of an agent — it binds the agent to everything needed to run it autonomously: an environment, credentials, initial events, and an optional schedule.

Write-only arguments are never stored in Terraform state or shown in plan output, and setting one needs Terraform 1.11 or later. Terraform cannot see when a write-only value changes, so to send a new value, also change the argument's `_wo_version` companion.

## Example Usage

```terraform
resource "anthropic_beta_deployment" "example_beta_deployment" {
  agent          = { agent = { id = "agent_011CZkYpogX7uDKUyvBTophP" } }
  environment_id = "env_011CZkZ9X2dpNyB7HsEFoRfW"
  initial_events = [
    {
      user_message = {
        content = [
          {
            text = { text = "Compile yesterday's orders into report.md." }
          },
        ]
      }
    },
  ]
  name = "Daily order report"
  schedule = {
    cron = {
      expression = "0 9 * * 1-5"
      timezone   = "America/Los_Angeles"
    }
  }
}
```

<!-- schema generated by tfplugindocs -->
## Schema

### Required

- `agent` (Attributes) Agent to deploy, given as an `agent` object with the agent's `id` and an optional `version`. The agent must exist and not be archived. (see [below for nested schema](#nestedatt--agent))
- `environment_id` (String) ID of the `environment` defining the container configuration for sessions created from this deployment.
- `initial_events` (Attributes List) Events to send to each session immediately after creation. At least 1, maximum 50. (see [below for nested schema](#nestedatt--initial_events))
- `name` (String) Human-readable name for the deployment.

### Optional

- `async_tools` (Attributes) Whether the agent can keep working and respond to messages while its tool calls run. Applies to each session created from this deployment. With `enabled`, the request gets a 400 if a model that the agent can use does not support async tools. A new deployment defaults to `disabled`. Removing this attribute keeps the current value, so set it to `disabled` to turn async tools off. (see [below for nested schema](#nestedatt--async_tools))
- `betas` (List of String) Values to send in the `anthropic-beta` header, in addition to `managed-agents-2026-04-01` (always sent) and the provider's `betas`. Changing only this list updates the resource in place. If the API stops accepting a value, correct the list and run `terraform apply -refresh=false`.
- `budget` (Attributes) Enforced spend ceiling stamped onto each session created from this deployment, copied at session-creation time. Omit to leave sessions uncapped. The deployment agent's model must have a public list price, or the request is rejected; a multiagent roster is re-validated in full when each fire copies the cap, which fails closed the same way. (see [below for nested schema](#nestedatt--budget))
- `description` (String) Description of what the deployment does.
- `metadata` (Map of String) Arbitrary key-value metadata. Maximum 16 pairs, keys up to 64 chars, values up to 512 chars.
- `resources` (Attributes List) Resources (e.g. repositories, files) to mount into each session's container. Maximum 500. (see [below for nested schema](#nestedatt--resources))
- `schedule` (Attributes) Optional recurring cron schedule. When present, the deployment fires automatically. Both expression and timezone are required when schedule is set.

Without `budget`, sessions have no spend cap of their own. A budget applies per session, not across runs. (see [below for nested schema](#nestedatt--schedule))
- `vault_ids` (List of String) Vault IDs for stored credentials the agent can use during sessions created from this deployment. Maximum 50.

### Read-Only

- `archived_at` (String) Time the deployment was archived. Null if not archived.
- `created_at` (String) Time the deployment was created.
- `id` (String) Unique identifier for this deployment.
- `paused_reason` (Attributes) Why the deployment is `paused`. Non-null exactly when `status` is `paused`; null otherwise. (see [below for nested schema](#nestedatt--paused_reason))
- `status` (String) Computed status of the deployment: `active` or `paused`. Archived deployments report `active` with `archived_at` set.
Available values: "active", "paused".
- `updated_at` (String) Time the deployment was last updated.

<a id="nestedatt--agent"></a>
### Nested Schema for `agent`

Required:

- `agent` (Attributes) (see [below for nested schema](#nestedatt--agent--agent))

<a id="nestedatt--agent--agent"></a>
### Nested Schema for `agent.agent`

Optional:

- `id` (String) The `agent` ID.
- `version` (Number) The agent version to deploy. If you omit it, the deployment pins the latest version when it is created or `id` changes, and removing it keeps the current version. To follow new versions, set it to the agent's `version`.



<a id="nestedatt--initial_events"></a>
### Nested Schema for `initial_events`

Optional:

- `system_message` (Attributes) (see [below for nested schema](#nestedatt--initial_events--system_message))
- `user_define_outcome` (Attributes) (see [below for nested schema](#nestedatt--initial_events--user_define_outcome))
- `user_message` (Attributes) (see [below for nested schema](#nestedatt--initial_events--user_message))

<a id="nestedatt--initial_events--system_message"></a>
### Nested Schema for `initial_events.system_message`

Optional:

- `content` (Attributes List) System content blocks to append. Text-only. (see [below for nested schema](#nestedatt--initial_events--system_message--content))

<a id="nestedatt--initial_events--system_message--content"></a>
### Nested Schema for `initial_events.system_message.content`

Required:

- `text` (Attributes) (see [below for nested schema](#nestedatt--initial_events--system_message--content--text))

<a id="nestedatt--initial_events--system_message--content--text"></a>
### Nested Schema for `initial_events.system_message.content.text`

Optional:

- `text` (String) The text content.




<a id="nestedatt--initial_events--user_define_outcome"></a>
### Nested Schema for `initial_events.user_define_outcome`

Optional:

- `description` (String) What the agent should produce. This is the task specification.
- `max_iterations` (Number) Eval→revision cycles before giving up. Default 3, max 20.
- `rubric` (Attributes) How to grade the outcome. Text or file reference. (see [below for nested schema](#nestedatt--initial_events--user_define_outcome--rubric))

<a id="nestedatt--initial_events--user_define_outcome--rubric"></a>
### Nested Schema for `initial_events.user_define_outcome.rubric`

Optional:

- `file` (Attributes) (see [below for nested schema](#nestedatt--initial_events--user_define_outcome--rubric--file))
- `text` (Attributes) (see [below for nested schema](#nestedatt--initial_events--user_define_outcome--rubric--text))

<a id="nestedatt--initial_events--user_define_outcome--rubric--file"></a>
### Nested Schema for `initial_events.user_define_outcome.rubric.file`

Optional:

- `file_id` (String) ID of the rubric file.


<a id="nestedatt--initial_events--user_define_outcome--rubric--text"></a>
### Nested Schema for `initial_events.user_define_outcome.rubric.text`

Optional:

- `content` (String) Rubric content. Plain text or markdown — the grader treats it as freeform text. Maximum 262144 characters.




<a id="nestedatt--initial_events--user_message"></a>
### Nested Schema for `initial_events.user_message`

Optional:

- `content` (Attributes List) Array of content blocks for the user message. (see [below for nested schema](#nestedatt--initial_events--user_message--content))

<a id="nestedatt--initial_events--user_message--content"></a>
### Nested Schema for `initial_events.user_message.content`

Optional:

- `document` (Attributes) (see [below for nested schema](#nestedatt--initial_events--user_message--content--document))
- `image` (Attributes) (see [below for nested schema](#nestedatt--initial_events--user_message--content--image))
- `text` (Attributes) (see [below for nested schema](#nestedatt--initial_events--user_message--content--text))

<a id="nestedatt--initial_events--user_message--content--document"></a>
### Nested Schema for `initial_events.user_message.content.document`

Optional:

- `context` (String) Additional context about the document for the model.
- `source` (Attributes) The source of the document data. (see [below for nested schema](#nestedatt--initial_events--user_message--content--document--source))
- `title` (String) The title of the document.

<a id="nestedatt--initial_events--user_message--content--document--source"></a>
### Nested Schema for `initial_events.user_message.content.document.source`

Optional:

- `base64` (Attributes) (see [below for nested schema](#nestedatt--initial_events--user_message--content--document--source--base64))
- `file` (Attributes) (see [below for nested schema](#nestedatt--initial_events--user_message--content--document--source--file))
- `text` (Attributes) (see [below for nested schema](#nestedatt--initial_events--user_message--content--document--source--text))
- `url` (Attributes) (see [below for nested schema](#nestedatt--initial_events--user_message--content--document--source--url))

<a id="nestedatt--initial_events--user_message--content--document--source--base64"></a>
### Nested Schema for `initial_events.user_message.content.document.source.base64`

Optional:

- `data` (String) Base64-encoded document data.
- `media_type` (String) MIME type of the document (e.g., "application/pdf").


<a id="nestedatt--initial_events--user_message--content--document--source--file"></a>
### Nested Schema for `initial_events.user_message.content.document.source.file`

Optional:

- `file_id` (String) ID of a previously uploaded file.


<a id="nestedatt--initial_events--user_message--content--document--source--text"></a>
### Nested Schema for `initial_events.user_message.content.document.source.text`

Optional:

- `data` (String) The plain text content.


<a id="nestedatt--initial_events--user_message--content--document--source--url"></a>
### Nested Schema for `initial_events.user_message.content.document.source.url`

Optional:

- `url` (String) URL of the document to fetch.




<a id="nestedatt--initial_events--user_message--content--image"></a>
### Nested Schema for `initial_events.user_message.content.image`

Optional:

- `source` (Attributes) The source of the image data. (see [below for nested schema](#nestedatt--initial_events--user_message--content--image--source))

<a id="nestedatt--initial_events--user_message--content--image--source"></a>
### Nested Schema for `initial_events.user_message.content.image.source`

Optional:

- `base64` (Attributes) (see [below for nested schema](#nestedatt--initial_events--user_message--content--image--source--base64))
- `file` (Attributes) (see [below for nested schema](#nestedatt--initial_events--user_message--content--image--source--file))
- `url` (Attributes) (see [below for nested schema](#nestedatt--initial_events--user_message--content--image--source--url))

<a id="nestedatt--initial_events--user_message--content--image--source--base64"></a>
### Nested Schema for `initial_events.user_message.content.image.source.base64`

Optional:

- `data` (String) Base64-encoded image data.
- `media_type` (String) MIME type of the image (e.g., "image/png", "image/jpeg", "image/gif", "image/webp").


<a id="nestedatt--initial_events--user_message--content--image--source--file"></a>
### Nested Schema for `initial_events.user_message.content.image.source.file`

Optional:

- `file_id` (String) ID of a previously uploaded file.


<a id="nestedatt--initial_events--user_message--content--image--source--url"></a>
### Nested Schema for `initial_events.user_message.content.image.source.url`

Optional:

- `url` (String) URL of the image to fetch.




<a id="nestedatt--initial_events--user_message--content--text"></a>
### Nested Schema for `initial_events.user_message.content.text`

Optional:

- `text` (String) The text content.





<a id="nestedatt--async_tools"></a>
### Nested Schema for `async_tools`

Optional:

- `disabled` (Attributes) (see [below for nested schema](#nestedatt--async_tools--disabled))
- `enabled` (Attributes) (see [below for nested schema](#nestedatt--async_tools--enabled))

<a id="nestedatt--async_tools--disabled"></a>
### Nested Schema for `async_tools.disabled`


<a id="nestedatt--async_tools--enabled"></a>
### Nested Schema for `async_tools.enabled`



<a id="nestedatt--budget"></a>
### Nested Schema for `budget`

Required:

- `limit` (Attributes) (see [below for nested schema](#nestedatt--budget--limit))

<a id="nestedatt--budget--limit"></a>
### Nested Schema for `budget.limit`

Optional:

- `max_list_cost` (Attributes) Maximum list cost the session may accrue. List price is used regardless of any negotiated discount, so the cap fires at or before the actual charge. (see [below for nested schema](#nestedatt--budget--limit--max_list_cost))

<a id="nestedatt--budget--limit--max_list_cost"></a>
### Nested Schema for `budget.limit.max_list_cost`

Required:

- `amount` (String) Amount in minor units of the currency, as an integer decimal string with no leading zeros: "2500" is $25.00 and "50" is fifty cents. A string rather than a number so no float rounding is ever applied.
- `currency` (String) Uppercase ISO-4217 currency code. `USD` is the only currency currently supported; the accepted set is closed and grows only when a new currency is priced.
Available values: "USD".




<a id="nestedatt--resources"></a>
### Nested Schema for `resources`

Optional:

- `file` (Attributes) (see [below for nested schema](#nestedatt--resources--file))
- `github_repository` (Attributes) (see [below for nested schema](#nestedatt--resources--github_repository))
- `memory_store` (Attributes) (see [below for nested schema](#nestedatt--resources--memory_store))

<a id="nestedatt--resources--file"></a>
### Nested Schema for `resources.file`

Optional:

- `file_id` (String) ID of a previously uploaded file.
- `mount_path` (String) Mount path in the container. Defaults to `/mnt/session/uploads/<file_id>`.


<a id="nestedatt--resources--github_repository"></a>
### Nested Schema for `resources.github_repository`

Optional:

- `authorization_token_wo` (String, Sensitive, [Write-only](https://developer.hashicorp.com/terraform/language/resources/ephemeral#write-only-arguments)) GitHub authorization token used to clone the repository. Required for private repositories; optional for public ones.
- `authorization_token_wo_version` (Number) Terraform never stores `authorization_token_wo`, so it cannot tell when the value changes. Set this to any number and change it whenever `authorization_token_wo` changes: a change sends the configured `authorization_token_wo` to the API in place. It is not sent to the API itself.
- `checkout` (Attributes) Branch or commit to check out. Defaults to the repository's default branch. (see [below for nested schema](#nestedatt--resources--github_repository--checkout))
- `mount_path` (String) Mount path in the container. Defaults to `/workspace/<repo-name>`.
- `url` (String) Github URL of the repository

<a id="nestedatt--resources--github_repository--checkout"></a>
### Nested Schema for `resources.github_repository.checkout`

Optional:

- `branch` (Attributes) (see [below for nested schema](#nestedatt--resources--github_repository--checkout--branch))
- `commit` (Attributes) (see [below for nested schema](#nestedatt--resources--github_repository--checkout--commit))

<a id="nestedatt--resources--github_repository--checkout--branch"></a>
### Nested Schema for `resources.github_repository.checkout.branch`

Optional:

- `name` (String) Branch name to check out.


<a id="nestedatt--resources--github_repository--checkout--commit"></a>
### Nested Schema for `resources.github_repository.checkout.commit`

Optional:

- `sha` (String) Full commit SHA to check out.




<a id="nestedatt--resources--memory_store"></a>
### Nested Schema for `resources.memory_store`

Optional:

- `access` (String) Access mode for the mounted store. Defaults to read_write. read_only mounts the store as a read-only filesystem.
Available values: "read_write", "read_only".
- `instructions` (String) Per-attachment guidance for the agent on how to use this store. Rendered into the memory section of the system prompt. Max 4096 chars.
- `memory_store_id` (String) The memory store ID (memstore_...). Must belong to the caller's organization and workspace.



<a id="nestedatt--schedule"></a>
### Nested Schema for `schedule`

Required:

- `cron` (Attributes) (see [below for nested schema](#nestedatt--schedule--cron))

<a id="nestedatt--schedule--cron"></a>
### Nested Schema for `schedule.cron`

Optional:

- `expression` (String) 5-field POSIX cron expression: minute hour day-of-month month day-of-week (e.g., "0 9 * * 1-5" for weekdays at 9am). Day-of-week is 0-7 where 0 and 7 both mean Sunday. Extended cron syntax - seconds or year fields, and the special characters L, W, #, and ? - is not supported, nor are predefined shortcuts (@daily).
- `timezone` (String) Required. IANA timezone identifier (e.g., "America/Los_Angeles", "UTC"). Validated against the IANA timezone database.

Read-Only:

- `last_run_at` (String) Time the most recent scheduled run actually started. Null until one completes; preserved after the deployment is archived. Manual runs do not update this.
- `upcoming_runs_at` (List of String) Up to 5 timestamps of upcoming cron occurrences. Non-empty for active and paused deployments (reflects what the schedule would do if unpaused); empty once the deployment is archived (`archived_at` set). Each fire is offset by a small per-schedule jitter, so a run will actually start at or shortly after its listed time.



<a id="nestedatt--paused_reason"></a>
### Nested Schema for `paused_reason`

Read-Only:

- `error` (Attributes) (see [below for nested schema](#nestedatt--paused_reason--error))
- `manual` (Attributes) (see [below for nested schema](#nestedatt--paused_reason--manual))

<a id="nestedatt--paused_reason--error"></a>
### Nested Schema for `paused_reason.error`

Read-Only:

- `error` (Attributes) The failed run's error. (see [below for nested schema](#nestedatt--paused_reason--error--error))

<a id="nestedatt--paused_reason--error--error"></a>
### Nested Schema for `paused_reason.error.error`

Read-Only:

- `agent_archived_error` (Attributes) (see [below for nested schema](#nestedatt--paused_reason--error--error--agent_archived_error))
- `environment_archived_error` (Attributes) (see [below for nested schema](#nestedatt--paused_reason--error--error--environment_archived_error))
- `environment_not_found_error` (Attributes) (see [below for nested schema](#nestedatt--paused_reason--error--error--environment_not_found_error))
- `file_not_found_error` (Attributes) (see [below for nested schema](#nestedatt--paused_reason--error--error--file_not_found_error))
- `mcp_egress_blocked_error` (Attributes) (see [below for nested schema](#nestedatt--paused_reason--error--error--mcp_egress_blocked_error))
- `memory_store_archived_error` (Attributes) (see [below for nested schema](#nestedatt--paused_reason--error--error--memory_store_archived_error))
- `organization_disabled_error` (Attributes) (see [below for nested schema](#nestedatt--paused_reason--error--error--organization_disabled_error))
- `self_hosted_resources_unsupported_error` (Attributes) (see [below for nested schema](#nestedatt--paused_reason--error--error--self_hosted_resources_unsupported_error))
- `session_resource_not_found_error` (Attributes) (see [below for nested schema](#nestedatt--paused_reason--error--error--session_resource_not_found_error))
- `skill_not_found_error` (Attributes) (see [below for nested schema](#nestedatt--paused_reason--error--error--skill_not_found_error))
- `unknown_error` (Attributes) (see [below for nested schema](#nestedatt--paused_reason--error--error--unknown_error))
- `vault_archived_error` (Attributes) (see [below for nested schema](#nestedatt--paused_reason--error--error--vault_archived_error))
- `vault_not_found_error` (Attributes) (see [below for nested schema](#nestedatt--paused_reason--error--error--vault_not_found_error))
- `workspace_archived_error` (Attributes) (see [below for nested schema](#nestedatt--paused_reason--error--error--workspace_archived_error))

<a id="nestedatt--paused_reason--error--error--agent_archived_error"></a>
### Nested Schema for `paused_reason.error.error.agent_archived_error`


<a id="nestedatt--paused_reason--error--error--environment_archived_error"></a>
### Nested Schema for `paused_reason.error.error.environment_archived_error`


<a id="nestedatt--paused_reason--error--error--environment_not_found_error"></a>
### Nested Schema for `paused_reason.error.error.environment_not_found_error`


<a id="nestedatt--paused_reason--error--error--file_not_found_error"></a>
### Nested Schema for `paused_reason.error.error.file_not_found_error`


<a id="nestedatt--paused_reason--error--error--mcp_egress_blocked_error"></a>
### Nested Schema for `paused_reason.error.error.mcp_egress_blocked_error`


<a id="nestedatt--paused_reason--error--error--memory_store_archived_error"></a>
### Nested Schema for `paused_reason.error.error.memory_store_archived_error`


<a id="nestedatt--paused_reason--error--error--organization_disabled_error"></a>
### Nested Schema for `paused_reason.error.error.organization_disabled_error`


<a id="nestedatt--paused_reason--error--error--self_hosted_resources_unsupported_error"></a>
### Nested Schema for `paused_reason.error.error.self_hosted_resources_unsupported_error`


<a id="nestedatt--paused_reason--error--error--session_resource_not_found_error"></a>
### Nested Schema for `paused_reason.error.error.session_resource_not_found_error`


<a id="nestedatt--paused_reason--error--error--skill_not_found_error"></a>
### Nested Schema for `paused_reason.error.error.skill_not_found_error`


<a id="nestedatt--paused_reason--error--error--unknown_error"></a>
### Nested Schema for `paused_reason.error.error.unknown_error`


<a id="nestedatt--paused_reason--error--error--vault_archived_error"></a>
### Nested Schema for `paused_reason.error.error.vault_archived_error`


<a id="nestedatt--paused_reason--error--error--vault_not_found_error"></a>
### Nested Schema for `paused_reason.error.error.vault_not_found_error`


<a id="nestedatt--paused_reason--error--error--workspace_archived_error"></a>
### Nested Schema for `paused_reason.error.error.workspace_archived_error`




<a id="nestedatt--paused_reason--manual"></a>
### Nested Schema for `paused_reason.manual`

## Import

Import is supported using the following syntax:

The [`terraform import` command](https://developer.hashicorp.com/terraform/cli/commands/import) can be used, for example:

```shell
terraform import anthropic_beta_deployment.example_beta_deployment '<deployment_id>'
```
