---
# generated by https://github.com/hashicorp/terraform-plugin-docs
page_title: "anthropic_beta_environment Resource - Anthropic"
subcategory: ""
description: |-
  Unified Environment resource for both cloud and self-hosted environments.
---

# anthropic_beta_environment (Resource)

Unified Environment resource for both cloud and self-hosted environments.

## Example Usage

```terraform
resource "anthropic_beta_environment" "example_beta_environment" {
  name = "python-data-analysis"
  config = {
    cloud = {
      networking = {
        limited = {
          allow_package_managers = true
          allowed_hosts          = ["api.example.com"]
        }
      }
      packages = { pip = ["pandas", "numpy"] }
    }
  }
  description = "Python environment with data-analysis packages."
}
```

<!-- schema generated by tfplugindocs -->
## Schema

### Required

- `name` (String) Human-readable name for the environment

### Optional

- `betas` (List of String) Values to send in the `anthropic-beta` header, in addition to `managed-agents-2026-04-01` (always sent) and the provider's `betas`. Changing only this list updates the resource in place. If the API stops accepting a value, correct the list and run `terraform apply -refresh=false`.
- `config` (Attributes) Environment configuration (see [below for nested schema](#nestedatt--config))
- `deletion_protection` (Boolean) Whether Terraform refuses to destroy or replace the environment, which deletes it. Defaults to `true`. To destroy or replace it, set this to `false` and apply that change first.
- `description` (String) Optional description of the environment
- `metadata` (Map of String) User-provided metadata key-value pairs
- `scope` (String) The visibility scope for this environment. 'organization' makes the environment visible to all accounts. 'account' restricts visibility to the owning account only. API organizations support only 'organization'; 'account' is rejected. If not specified, defaults based on organization type.
Available values: "organization", "account".

### Read-Only

- `archived_at` (String) RFC 3339 timestamp when environment was archived, or null if not archived
- `created_at` (String) RFC 3339 timestamp when environment was created
- `id` (String) Environment identifier (e.g., 'env_...')
- `updated_at` (String) RFC 3339 timestamp when environment was last updated

<a id="nestedatt--config"></a>
### Nested Schema for `config`

Optional:

- `cloud` (Attributes) Environment type (see [below for nested schema](#nestedatt--config--cloud))
- `self_hosted` (Attributes) Environment type (see [below for nested schema](#nestedatt--config--self_hosted))

<a id="nestedatt--config--cloud"></a>
### Nested Schema for `config.cloud`

Optional:

- `networking` (Attributes) Network configuration policy. Omit on update to preserve the existing value. (see [below for nested schema](#nestedatt--config--cloud--networking))
- `packages` (Attributes) Package manager configuration. Under `limited` networking, requires `networking.allow_package_managers` to be `true`. Omit on update to preserve the existing value. (see [below for nested schema](#nestedatt--config--cloud--packages))

<a id="nestedatt--config--cloud--networking"></a>
### Nested Schema for `config.cloud.networking`

Optional:

- `limited` (Attributes) Network policy type (see [below for nested schema](#nestedatt--config--cloud--networking--limited))
- `unrestricted` (Attributes) Network policy type (see [below for nested schema](#nestedatt--config--cloud--networking--unrestricted))

<a id="nestedatt--config--cloud--networking--limited"></a>
### Nested Schema for `config.cloud.networking.limited`

Optional:

- `allow_mcp_servers` (Boolean) Permits outbound access to MCP server endpoints configured on the agent, beyond those listed in the `allowed_hosts` array. Defaults to `false`.
Removing it from the configuration keeps the current value.
- `allow_package_managers` (Boolean) Permits outbound access to public package registries (PyPI, npm, etc.) beyond those listed in the `allowed_hosts` array. Defaults to `false` on creation. Must be `true` when `packages` are specified.
Removing it from the configuration keeps the current value.
- `allowed_hosts` (List of String) Specifies domains the container can reach.

If you remove it from the configuration, the list keeps its current value.


<a id="nestedatt--config--cloud--networking--unrestricted"></a>
### Nested Schema for `config.cloud.networking.unrestricted`



<a id="nestedatt--config--cloud--packages"></a>
### Nested Schema for `config.cloud.packages`

Optional:

- `apt` (List of String) Ubuntu/Debian packages to install
- `cargo` (List of String) Rust packages to install
- `gem` (List of String) Ruby packages to install
- `go` (List of String) Go packages to install
- `npm` (List of String) Node.js packages to install
- `pip` (List of String) Python packages to install
- `type` (String) Package configuration type
Available values: "packages".



<a id="nestedatt--config--self_hosted"></a>
### Nested Schema for `config.self_hosted`

## Import

Import is supported using the following syntax:

The [`terraform import` command](https://developer.hashicorp.com/terraform/cli/commands/import) can be used, for example:

```shell
terraform import anthropic_beta_environment.example_beta_environment '<environment_id>'
```
