---
# generated by https://github.com/hashicorp/terraform-plugin-docs
page_title: "anthropic_beta_external_storage Resource - Anthropic"
subcategory: ""
description: |-
  A storage bucket in your organization's own cloud account. Anthropic writes inference data to it from each workspace it is attached to.
  It needs an organization-level credential. The API returns a 404 if Anthropic has not enabled External Storage for your organization.
  A create also activates the storage, which is when Anthropic checks the bucket, so set up the bucket and Anthropic's access to it first. If a check fails, the apply fails and shows the failed checks, and the next apply replaces the storage. Access to a Google Cloud Storage bucket takes 10 minutes to work after it is granted. Terraform doesn't activate storage that it imports. To use the storage, attach it to a workspace with inference_data_privacy on anthropic_beta_workspace.
  The API refuses to delete storage that is in use. A destroy, or a change that replaces the storage, then fails with the API's message, and Terraform keeps the storage in its state. On draining storage a refused delete can start a removal that cannot be undone: status.draining.removal_started is then true, and another destroy finishes the removal.
---

# anthropic_beta_external_storage (Resource)

A storage bucket in your organization's own cloud account. Anthropic writes inference data to it from each workspace it is attached to.

It needs an organization-level credential. The API returns a 404 if Anthropic has not enabled External Storage for your organization.

A create also activates the storage, which is when Anthropic checks the bucket, so set up the bucket and Anthropic's access to it first. If a check fails, the apply fails and shows the failed checks, and the next apply replaces the storage. Access to a Google Cloud Storage bucket takes 10 minutes to work after it is granted. Terraform doesn't activate storage that it imports. To use the storage, attach it to a workspace with `inference_data_privacy` on `anthropic_beta_workspace`.

The API refuses to delete storage that is in use. A destroy, or a change that replaces the storage, then fails with the API's message, and Terraform keeps the storage in its state. On `draining` storage a refused delete can start a removal that cannot be undone: `status.draining.removal_started` is then true, and another destroy finishes the removal.

## Example Usage

```terraform
resource "anthropic_beta_external_storage" "example_beta_external_storage" {
  provider_config = {
    aws = {
      account_id  = "111122223333"
      bucket_name = "acme-safety-retention"
      region      = "us-east-1"
    }
  }
}
```

<!-- schema generated by tfplugindocs -->
## Schema

### Required

- `provider_config` (Attributes) Cannot be updated in place: changing it replaces (destroys and re-creates) the resource. (see [below for nested schema](#nestedatt--provider_config))

### Optional

- `betas` (List of String) Values to send in the `anthropic-beta` header, in addition to `efs-2026-10-01` (always sent) and the provider's `betas`. Changing only this list updates the resource in place. If the API stops accepting a value, correct the list and run `terraform apply -refresh=false`.
- `display_name` (String) Human-friendly display name.
- `user_profile_id` (String) The user profile to bind the storage to. It can't be changed later. The storage can be attached only to Workspaces with this profile, and the bucket's setup must name the same ID.
Cannot be updated in place: changing it replaces (destroys and re-creates) the resource.

### Read-Only

- `created_at` (String)
- `id` (String) The External Storage ID, which starts with `estrg_`. Through Claude Platform on AWS, storage whose `provider_config.type` is `aws` has its bucket ARN as its ID instead: `arn:<partition>:s3:::<bucket_name>`, where `<partition>` is the partition of the bucket's region.
- `setup_template_version` (String) The version of Anthropic's setup template whose IAM role names this storage was found to use at activation. Null if no version was recorded, as for storage not yet activated or not on S3.
- `status` (Attributes) (see [below for nested schema](#nestedatt--status))
- `updated_at` (String)

<a id="nestedatt--provider_config"></a>
### Nested Schema for `provider_config`

Optional:

- `aws` (Attributes) (see [below for nested schema](#nestedatt--provider_config--aws))
- `gcp` (Attributes) (see [below for nested schema](#nestedatt--provider_config--gcp))

<a id="nestedatt--provider_config--aws"></a>
### Nested Schema for `provider_config.aws`

Optional:

- `account_id` (String) 12-digit ID of the AWS account that owns the bucket.
- `bucket_name` (String) The bucket's name, without `s3://`: 3 to 63 lower-case letters, digits and hyphens, starting and ending with a letter or digit.
- `region` (String) The bucket's AWS region. Activating the storage fails if Anthropic can't use buckets in that region.


<a id="nestedatt--provider_config--gcp"></a>
### Nested Schema for `provider_config.gcp`

Optional:

- `bucket_name` (String) The bucket's name, without `gs://`: 3 to 63 lower-case letters, digits and hyphens, starting and ending with a letter or digit. It can't start with `goog` or contain `google`.
- `project_number` (String) Project number, not project ID, of the Google Cloud project that holds the bucket.
- `region` (String) The bucket's Google Cloud region, such as `us-east5`: one of the single regions that the setup guide lists. Dual-regions and multi-regions aren't supported.



<a id="nestedatt--status"></a>
### Nested Schema for `status`

Read-Only:

- `active` (Attributes) (see [below for nested schema](#nestedatt--status--active))
- `available` (Attributes) (see [below for nested schema](#nestedatt--status--available))
- `draining` (Attributes) (see [below for nested schema](#nestedatt--status--draining))
- `pending_configuration` (Attributes) (see [below for nested schema](#nestedatt--status--pending_configuration))

<a id="nestedatt--status--active"></a>
### Nested Schema for `status.active`

Read-Only:

- `healthy` (Boolean) Whether the bucket passed its latest recorded check. It can stay `true` after the bucket stops working, so don't use it for monitoring.
- `last_checked_at` (String) When the bucket's latest recorded check ran, in RFC 3339.


<a id="nestedatt--status--available"></a>
### Nested Schema for `status.available`

Read-Only:

- `healthy` (Boolean) Whether the bucket passed its latest recorded check. It can stay `true` after the bucket stops working, so don't use it for monitoring.
- `last_checked_at` (String) When the bucket's latest recorded check ran, in RFC 3339.


<a id="nestedatt--status--draining"></a>
### Nested Schema for `status.draining`

Read-Only:

- `healthy` (Boolean) Whether the bucket passed its latest recorded check. It can stay `true` after the bucket stops working, so don't use it for monitoring.
- `last_checked_at` (String) When the bucket's latest recorded check ran, in RFC 3339.
- `removal_started` (Boolean) True once a delete has started removing this storage, which can't be undone. It then can't be attached, and another delete finishes the removal.


<a id="nestedatt--status--pending_configuration"></a>
### Nested Schema for `status.pending_configuration`

## Import

Import is supported using the following syntax:

The [`terraform import` command](https://developer.hashicorp.com/terraform/cli/commands/import) can be used, for example:

```shell
terraform import anthropic_beta_external_storage.example_beta_external_storage '<external_storage_id>'
```
