---
# generated by https://github.com/hashicorp/terraform-plugin-docs
page_title: "anthropic_beta_memory Resource - Anthropic"
subcategory: ""
description: |-
  A text document at a path inside a memory store.
  content is null when the response uses view=basic. content_size_bytes and content_sha256 are always set, so you can detect changes without fetching the content. To retrieve, update, or delete a memory, pass its ID, which stays the same when its path changes.
  See the memory guide https://platform.claude.com/docs/en/managed-agents/memory#view-and-edit-memories to learn more about working with memories.
---

# anthropic_beta_memory (Resource)

A text document at a path inside a memory store.

`content` is `null` when the response uses `view=basic`. `content_size_bytes` and `content_sha256` are always set, so you can detect changes without fetching the content. To retrieve, update, or delete a memory, pass its ID, which stays the same when its path changes.

See the [memory guide](https://platform.claude.com/docs/en/managed-agents/memory#view-and-edit-memories) to learn more about working with memories.

## Example Usage

```terraform
resource "anthropic_beta_memory" "example_beta_memory" {
  memory_store_id = anthropic_beta_memory_store.example_beta_memory_store.id
  content         = "Re-run a failed job once before you investigate; a second failure is not a flake."
  path            = "/runbooks/flaky-jobs.md"
}
```

<!-- schema generated by tfplugindocs -->
## Schema

### Required

- `content` (String) The UTF-8 text content of the new memory. Pass `""` to create an empty memory.

The maximum size is 100 kB (102,400 bytes).
- `memory_store_id` (String) The ID of the memory store to create the memory in (`memstore_...`).
Cannot be updated in place: changing it replaces (destroys and re-creates) the resource.
- `path` (String) The path of the new memory, such as `/projects/foo/notes.md`. Paths are case-sensitive.

A path starts with `/` and has 1 to 20 segments. A segment can't be empty and can't be `.` or `..`. A path can't contain control characters, format characters, or the line and paragraph separators U+2028 and U+2029. It must be in Unicode Normalization Form C and at most 1,024 bytes long.

### Optional

- `betas` (List of String) Values to send in the `anthropic-beta` header, in addition to `agent-memory-2026-07-22` (always sent) and the provider's `betas`. Changing only this list updates the resource in place. If the API stops accepting a value, correct the list and run `terraform apply -refresh=false`.
- `precondition` (Attributes) The condition that the memory must meet for the update to apply. Omit it to update unconditionally.

If the condition fails, the request fails with HTTP status 409. (see [below for nested schema](#nestedatt--precondition))

### Read-Only

- `content_sha256` (String) Lowercase hex SHA-256 digest of the UTF-8 `content` bytes (64 characters). The server applies no normalization, so clients can compute the same hash locally for staleness checks and as the value for a `content_sha256` precondition on update. Always populated, regardless of `view`.
- `content_size_bytes` (Number) The size of the memory's `content` in UTF-8 bytes. It is set regardless of `view`.
- `created_at` (String) When this memory was created, in RFC 3339 format.
- `id` (String) The unique ID of the memory (`mem_...`). It stays the same when the memory's path changes.

To retrieve, update, or delete the memory, pass this ID.
- `memory_version_id` (String) The ID of the memory version that holds the memory's current content (`memver_...`).

Memory versions don't have a flag that marks the latest one. Compare their IDs with this field instead.

See the [memory guide](https://platform.claude.com/docs/en/managed-agents/memory#audit-memory-changes) to learn more about memory versions.
- `updated_at` (String) When the memory was last changed, in RFC 3339.

To find out who made the change, look at `created_by` on the memory version that `memory_version_id` references.

<a id="nestedatt--precondition"></a>
### Nested Schema for `precondition`

Required:

- `content_sha256` (Attributes) (see [below for nested schema](#nestedatt--precondition--content_sha256))

<a id="nestedatt--precondition--content_sha256"></a>
### Nested Schema for `precondition.content_sha256`

Optional:

- `content_sha256` (String) Expected `content_sha256` of the stored memory (64 lowercase hexadecimal characters). Typically the `content_sha256` returned by a prior read or list call. Because the server applies no content normalization, clients can also compute this locally as the SHA-256 of the UTF-8 content bytes.

## Import

Import is supported using the following syntax:

The [`terraform import` command](https://developer.hashicorp.com/terraform/cli/commands/import) can be used, for example:

```shell
terraform import anthropic_beta_memory.example_beta_memory '<memory_store_id>/<memory_id>'
```
