---
# generated by https://github.com/hashicorp/terraform-plugin-docs
page_title: "anthropic_beta_memory_store Resource - Anthropic"
subcategory: ""
description: |-
  A memory_store: a named container for agent memories, scoped to a workspace. Attach a store to a session via resources[] to mount it as a directory the agent can read and write.
---

# anthropic_beta_memory_store (Resource)

A `memory_store`: a named container for agent memories, scoped to a workspace. Attach a store to a session via `resources[]` to mount it as a directory the agent can read and write.

## Example Usage

```terraform
resource "anthropic_beta_memory_store" "example_beta_memory_store" {
  name        = "team-runbooks"
  description = "Runbooks the agent reads before acting and extends with what it learns."
}
```

<!-- schema generated by tfplugindocs -->
## Schema

### Required

- `name` (String) The name of the memory store, 1 to 255 characters long, without control characters. Names don't have to be unique in a workspace.

In a session, the store's directory under `/mnt/memory/` is based on this name. The name is lowercased and every run of characters other than ASCII letters and digits becomes one hyphen. The session's memory store resource gives the exact path in `mount_path`.

See the [memory guide](https://platform.claude.com/docs/en/managed-agents/memory#how-the-agent-accesses-memory) to learn more about how agents access memory stores.

### Optional

- `betas` (List of String) Values to send in the `anthropic-beta` header, in addition to `agent-memory-2026-07-22` (always sent) and the provider's `betas`. Changing only this list updates the resource in place. If the API stops accepting a value, correct the list and run `terraform apply -refresh=false`.
- `deletion_protection` (Boolean) Whether Terraform refuses to destroy or replace the memory store, which deletes it. Defaults to `true`. To destroy or replace it, set this to `false` and apply that change first.
- `description` (String) Free-text description of what the store contains, up to 1,024 characters. Included in the agent's system prompt when the store is attached, so word it to be useful to the agent.
- `metadata` (Map of String) Key-value pairs for your own use, such as the end user that the store belongs to. The agent doesn't see them.

A store has at most 16 pairs. Keys are 1 to 64 characters long and values at most 512 characters.

### Read-Only

- `archived_at` (String) When the memory store was archived, in RFC 3339, or `null` if it hasn't been.

Archiving can't be undone. An archived store can't be attached to new sessions. You can't create or update its memories or update the store. You can still read and delete its memories, redact their versions, and delete the store.

See the [memory guide](https://platform.claude.com/docs/en/managed-agents/memory#archive-a-store) to learn more about archiving.
- `created_at` (String) When the memory store was created, in RFC 3339.
- `id` (String) The unique ID of the memory store (`memstore_...`). Use it to attach the store to a session.
- `updated_at` (String) When the memory store was last changed, in RFC 3339.

Changing its `name`, `description`, or `metadata` updates it. Archiving the store does too. Changes to the store's memories don't.

## Import

Import is supported using the following syntax:

The [`terraform import` command](https://developer.hashicorp.com/terraform/cli/commands/import) can be used, for example:

```shell
terraform import anthropic_beta_memory_store.example_beta_memory_store '<memory_store_id>'
```
