---
# generated by https://github.com/hashicorp/terraform-plugin-docs
page_title: "anthropic_beta_organization_webhook Resource - Anthropic"
subcategory: ""
description: |-
  A webhook endpoint that belongs to the organization rather than to one of its workspaces: an HTTPS URL that receives a signed request for each event it subscribes to.
  It needs an organization-level credential. The API returns a 404 if Anthropic has not enabled the feature for your organization, or if the org:admin token is tied to a workspace other than the default one.
  The signing secret is not an attribute, so Terraform does not store it. After the endpoint is created, regenerate the secret with the API (POST /v1/organizations/webhooks/{webhook_endpoint_id}/regenerate_signing_secret, with the resource's id) and store the value it returns. Deliveries can start as soon as the endpoint is created, so the receiver cannot verify them until the secret is regenerated and stored. A replacement creates a new endpoint with a new secret, so regenerate the secret again after one.
---

# anthropic_beta_organization_webhook (Resource)

A webhook endpoint that belongs to the organization rather than to one of its workspaces: an HTTPS URL that receives a signed request for each event it subscribes to.

It needs an organization-level credential. The API returns a 404 if Anthropic has not enabled the feature for your organization, or if the `org:admin` token is tied to a workspace other than the default one.

The signing secret is not an attribute, so Terraform does not store it. After the endpoint is created, regenerate the secret with the API (`POST /v1/organizations/webhooks/{webhook_endpoint_id}/regenerate_signing_secret`, with the resource's `id`) and store the value it returns. Deliveries can start as soon as the endpoint is created, so the receiver cannot verify them until the secret is regenerated and stored. A replacement creates a new endpoint with a new secret, so regenerate the secret again after one.

## Example Usage

```terraform
resource "anthropic_beta_organization_webhook" "example_beta_organization_webhook" {
  enabled_events = [
    "user_profile.enforcement_action_opened",
    "user_profile.enforcement_action_resolved",
  ]
  url  = "https://example.com/anthropic-webhooks"
  name = "Enforcement actions"
}
```

<!-- schema generated by tfplugindocs -->
## Schema

### Required

- `enabled_events` (Set of String) The event types to deliver to the endpoint. Must list at least one.
- `url` (String, Sensitive) The HTTPS URL that deliveries are sent to.

### Optional

- `betas` (List of String) Values to send in the `anthropic-beta` header, in addition to `webhooks-2026-10-07` (always sent) and the provider's `betas`. Changing only this list updates the resource in place. If the API stops accepting a value, correct the list and run `terraform apply -refresh=false`.
- `description` (String) Notes about the endpoint. Removing `description` from the configuration keeps the current value; to clear it, set it to `""`.
- `name` (String) A short label for the endpoint. Removing `name` from the configuration keeps the current value; to clear it, set it to `""`.

### Read-Only

- `created_at` (String) When the endpoint was created, in RFC 3339 format.
- `disabled_reason` (String) Why Anthropic disabled the endpoint automatically. An empty string when the endpoint is enabled, or when you disabled it.
- `id` (String) ID of the webhook endpoint.
- `state` (String) Whether deliveries are sent to the endpoint.

Terraform does not change `state`. To disable an endpoint, or to enable it again after the API disables it (`disabled_reason` says why), use the API.
Available values: "disabled", "enabled".
- `updated_at` (String) When the endpoint was last changed, in RFC 3339 format.

## Import

Import is supported using the following syntax:

The [`terraform import` command](https://developer.hashicorp.com/terraform/cli/commands/import) can be used, for example:

```shell
terraform import anthropic_beta_organization_webhook.example_beta_organization_webhook '<webhook_endpoint_id>'
```
