---
# generated by https://github.com/hashicorp/terraform-plugin-docs
page_title: "anthropic_beta_rbac_group Resource - Anthropic"
subcategory: ""
description: |-
  
---

# anthropic_beta_rbac_group (Resource)



## Example Usage

```terraform
resource "anthropic_beta_rbac_group" "example_beta_rbac_group" {
  name = "Engineering"
}
```

<!-- schema generated by tfplugindocs -->
## Schema

### Required

- `name` (String) Name of the RBAC Group. Not uniqueness-enforced.

### Optional

- `deletion_protection` (Boolean) Whether Terraform refuses to destroy or replace the RBAC group, which deletes it. Defaults to `true`. To destroy or replace it, set this to `false` and apply that change first.

### Read-Only

- `created_at` (String) RFC 3339 timestamp of when the RBAC Group was created.
- `id` (String) ID of the RBAC Group.
- `role_ids` (List of String) RBAC Role IDs attached to this RBAC Group. Role attachment is managed in the admin settings and is read-only on this API. `null` means role data was temporarily unavailable — retry to distinguish from an empty list.
- `source_type` (String) How the RBAC Group was created: `"direct"` for groups created directly (for example, in the organization's admin settings), `"scim"` for groups provisioned by the identity provider.
Available values: "direct", "scim".
- `updated_at` (String) RFC 3339 timestamp of when the RBAC Group was last updated.

## Import

Import is supported using the following syntax:

The [`terraform import` command](https://developer.hashicorp.com/terraform/cli/commands/import) can be used, for example:

```shell
terraform import anthropic_beta_rbac_group.example_beta_rbac_group '<rbac_group_id>'
```
