---
# generated by https://github.com/hashicorp/terraform-plugin-docs
page_title: "anthropic_beta_rbac_group_member Resource - Anthropic"
subcategory: ""
description: |-
  
---

# anthropic_beta_rbac_group_member (Resource)



## Example Usage

```terraform
resource "anthropic_beta_rbac_group_member" "example_beta_rbac_group_member" {
  rbac_group_id = anthropic_beta_rbac_group.example_beta_rbac_group.id
  user_id       = "user_01WxYzAbCdEfGhJkMnPqRsTu"
}
```

<!-- schema generated by tfplugindocs -->
## Schema

### Required

- `rbac_group_id` (String) ID of the RBAC Group.
Cannot be updated in place: changing it replaces (destroys and re-creates) the resource.
- `user_id` (String) ID of the User.
Cannot be updated in place: changing it replaces (destroys and re-creates) the resource.

### Read-Only

- `created_at` (String) RFC 3339 timestamp of when the User was added to the RBAC Group.
- `email` (String) Email of the User.
- `id` (String) ID of the User.

## Import

Import is supported using the following syntax:

The [`terraform import` command](https://developer.hashicorp.com/terraform/cli/commands/import) can be used, for example:

```shell
terraform import anthropic_beta_rbac_group_member.example_beta_rbac_group_member '<rbac_group_id>/<user_id>'
```
