---
# generated by https://github.com/hashicorp/terraform-plugin-docs
page_title: "anthropic_beta_skill Resource - Anthropic"
subcategory: ""
description: |-
  A Claude skill: a directory of files with a SKILL.md at its root. This is the beta version of anthropic_skill. Changing a file publishes a new version. Changing the name in SKILL.md, together with its directory, replaces the skill. Destroying or replacing the skill deletes every published version. If someone publishes a version outside Terraform, the next apply publishes your files again.
---

# anthropic_beta_skill (Resource)

A Claude skill: a directory of files with a `SKILL.md` at its root. This is the beta version of `anthropic_skill`. Changing a file publishes a new version. Changing the `name` in `SKILL.md`, together with its directory, replaces the skill. Destroying or replacing the skill deletes every published version. If someone publishes a version outside Terraform, the next apply publishes your files again.

## Example Usage

```terraform
resource "anthropic_beta_skill" "example_beta_skill" {
  display_name = "House SQL style"

  # Put all files in one top-level directory, with SKILL.md at its root.
  file {
    path    = "sql-style/SKILL.md"
    content = <<-EOT
      ---
      name: sql-style
      description: Write SQL that follows the team's house style.
      ---

      Lowercase keywords, one clause per line, CTEs over nested subqueries.
    EOT
  }

  file {
    path    = "sql-style/conventions.md"
    content = "- lowercase keywords\n- one clause per line\n- prefer CTEs\n"
  }
}

# Publishes every file under runbooks/. The directory's name must match the
# `name` in runbooks/SKILL.md.
resource "anthropic_beta_skill" "from_directory" {
  dynamic "file" {
    for_each = fileset(path.module, "runbooks/**")
    content {
      path   = file.value
      source = "${path.module}/${file.value}"
    }
  }
}
```

<!-- schema generated by tfplugindocs -->
## Schema

### Optional

- `betas` (List of String) Values to send in the `anthropic-beta` header, in addition to the provider's `betas`. Changing only this list updates the resource in place. If the API stops accepting a value, correct the list and run `terraform apply -refresh=false`.
- `deletion_protection` (Boolean) Whether Terraform refuses to destroy or replace the skill, which deletes it. Defaults to `true`. To destroy or replace it, set this to `false` and apply that change first.
- `display_name` (String) Single-line label for the skill, at most 255 characters. Defaults to the `name` in `SKILL.md`. Changing it replaces the skill, which deletes every published version.
- `file` (Block Set) A file in the skill. Put all files in one top-level directory, with `SKILL.md` at its root. Declare every file, because a new version contains only the files declared here. (see [below for nested schema](#nestedblock--file))

### Read-Only

- `created_at` (String) When the skill was created.
- `id` (String) Unique identifier for the skill.
- `latest_version_id` (String) ID of the skill's newest version.
- `source` (String) Where the skill comes from: `custom` for a skill that Terraform manages.
- `source_sha256` (Map of String) The SHA-256 of each file whose content comes from `source`, as lowercase hex, keyed by the file's `path`.
- `type` (String) Object type.
- `updated_at` (String) When the skill (its latest version) was last updated.

<a id="nestedblock--file"></a>
### Nested Schema for `file`

Required:

- `path` (String) Path of the file in the skill, such as `"my-skill/SKILL.md"`.

Optional:

- `content` (String) The file's content as UTF-8 text. Set exactly one of `content` and `source`.
- `source` (String) Path of a file on disk to upload, such as `"${path.module}/files/template.xlsx"`. Use it for binary or large files. State stores only the file's SHA-256. Set exactly one of `content` and `source`.

## Import

Import is supported using the following syntax:

The [`terraform import` command](https://developer.hashicorp.com/terraform/cli/commands/import) can be used, for example:

```shell
terraform import anthropic_beta_skill.example_beta_skill '<skill_id>'
```
