---
# generated by https://github.com/hashicorp/terraform-plugin-docs
page_title: "anthropic_beta_spend_limit Resource - Anthropic"
subcategory: ""
description: |-
  A configured spend limit: a cap on metered spend for one scope and period.
---

# anthropic_beta_spend_limit (Resource)

A configured spend limit: a cap on metered spend for one scope and period.

## Example Usage

```terraform
resource "anthropic_beta_spend_limit" "example_beta_spend_limit" {
  amount = "50000"
  scope  = { user = { user_id = "user_01WxYzAbCdEfGhJkMnPqRsTu" } }
  period = "monthly"
}
```

<!-- schema generated by tfplugindocs -->
## Schema

### Required

- `amount` (String) Limit amount as a non-negative integer decimal string in the minor unit of the organization's billing currency (cents for USD): "50000" is $500.00.
- `scope` (Attributes) What the limit applies to. Claude Enterprise organizations set `user` limits. Claude Console organizations set `organization` and `workspace` limits. Any other combination returns 400. Setting `organization` and `workspace` limits through the API is in an early access preview. To request access, contact your Anthropic account team.

An organization has one limit per scope and period. If a limit already exists for this `scope` and `period`, applying the resource takes that limit over and sets its `amount`, and destroying the resource deletes it.

When `scope` or `period` changes, Terraform deletes the old limit before it creates the new one. If the create fails, neither limit is in place until the next successful apply.
Cannot be updated in place: changing it replaces (destroys and re-creates) the resource. (see [below for nested schema](#nestedatt--scope))

### Optional

- `betas` (List of String) Values to send in the `anthropic-beta` header, in addition to the provider's `betas`. Changing only this list updates the resource in place. If the API stops accepting a value, correct the list and run `terraform apply -refresh=false`.
- `period` (String) Length of the window the limit resets over. `amount` caps spend within each period.

Not every organization can use every period. When `period` changes, Terraform deletes the old limit before it creates the new one, so if the API refuses the new value, no limit is in place until the next successful apply.
Available values: "daily", "monthly", "weekly".
Cannot be updated in place: configuring a different value replaces (destroys and re-creates) the resource.

### Read-Only

- `auto_raise` (Attributes) Read-only. The automatic raise on this limit, or `null` if it has none. Only a Claude Enterprise member's per-user limit can have one. The raise is set when the member's spend-limit increase request is approved automatically, and Anthropic reverts the limit some time after the raise's `expires_at`. Setting the limit to a different amount before the revert, through this API or in claude.ai, ends the raise for good: this field becomes `null` and the limit is not reverted, even if a later write sets the raised amount again. Setting the same amount leaves the raise in place, and the limit still reverts. A later period's automatic approval can start a new raise on the same limit. (see [below for nested schema](#nestedatt--auto_raise))
- `created_at` (String) RFC 3339 datetime at which the spend limit was created.
- `currency` (String) ISO 4217 code of the organization's billing currency; the unit for `amount`.
- `id` (String) Unique tagged ID of the spend limit (`spl_...`).
- `is_enabled` (Boolean) Read-only. `false` when extra usage is switched off for this organization (`organization` limit); `amount` is kept and applies again when it's switched back on. Always `true` for other limits.
- `updated_at` (String) RFC 3339 datetime at which the spend limit was last modified.

<a id="nestedatt--scope"></a>
### Nested Schema for `scope`

Optional:

- `organization` (Attributes) (see [below for nested schema](#nestedatt--scope--organization))
- `user` (Attributes) Scope type. Always `user` for this scope. (see [below for nested schema](#nestedatt--scope--user))
- `workspace` (Attributes) Scope type. Always `workspace` for this scope. (see [below for nested schema](#nestedatt--scope--workspace))

<a id="nestedatt--scope--organization"></a>
### Nested Schema for `scope.organization`


<a id="nestedatt--scope--user"></a>
### Nested Schema for `scope.user`

Optional:

- `user_id` (String) Tagged ID of the member the spend limit applies to.


<a id="nestedatt--scope--workspace"></a>
### Nested Schema for `scope.workspace`

Optional:

- `workspace_id` (String) Tagged ID of the workspace the spend limit applies to.



<a id="nestedatt--auto_raise"></a>
### Nested Schema for `auto_raise`

Read-Only:

- `expires_at` (String) RFC 3339 datetime at which the raise expires: the start of the limit's next period. The limit keeps the raised amount until Anthropic reverts it some time later, so this can be in the past.
- `reverts_to` (Attributes) What the revert does: restore the member's earlier per-user amount, or remove this limit so an inherited one applies again. (see [below for nested schema](#nestedatt--auto_raise--reverts_to))
- `spend_limit_increase_request_id` (String) Tagged ID (`slir_...`) of the spend-limit increase request whose automatic approval set this limit.

<a id="nestedatt--auto_raise--reverts_to"></a>
### Nested Schema for `auto_raise.reverts_to`

Read-Only:

- `amount` (Attributes) Always `amount` for this variant. (see [below for nested schema](#nestedatt--auto_raise--reverts_to--amount))
- `inherited` (Attributes) Always `inherited` for this variant. (see [below for nested schema](#nestedatt--auto_raise--reverts_to--inherited))

<a id="nestedatt--auto_raise--reverts_to--amount"></a>
### Nested Schema for `auto_raise.reverts_to.amount`

Read-Only:

- `amount` (String) The per-user limit the member had before the raise, as a non-negative integer decimal string in the minor unit of the limit's `currency`.


<a id="nestedatt--auto_raise--reverts_to--inherited"></a>
### Nested Schema for `auto_raise.reverts_to.inherited`

## Import

Import is supported using the following syntax:

The [`terraform import` command](https://developer.hashicorp.com/terraform/cli/commands/import) can be used, for example:

```shell
terraform import anthropic_beta_spend_limit.example_beta_spend_limit '<spend_limit_id>'
```
