---
# generated by https://github.com/hashicorp/terraform-plugin-docs
page_title: "anthropic_beta_telemetry_destination Resource - Anthropic"
subcategory: ""
description: |-
  An OpenTelemetry destination: an OTLP/HTTP endpoint, the request headers sent with every delivery to it, what the exported spans contain, and which workspaces it covers. A destination belongs to an organization. A workspace's spans go to every enabled destination that covers it.
  Write-only arguments are never stored in Terraform state or shown in plan output, and setting one needs Terraform 1.11 or later. Terraform cannot see when a write-only value changes, so to send a new value, also change the argument's _wo_version companion.
---

# anthropic_beta_telemetry_destination (Resource)

An OpenTelemetry destination: an OTLP/HTTP endpoint, the request headers sent with every delivery to it, what the exported spans contain, and which workspaces it covers. A destination belongs to an organization. A workspace's spans go to every enabled destination that covers it.

Write-only arguments are never stored in Terraform state or shown in plan output, and setting one needs Terraform 1.11 or later. Terraform cannot see when a write-only value changes, so to send a new value, also change the argument's `_wo_version` companion.

## Example Usage

```terraform
resource "anthropic_beta_telemetry_destination" "example_beta_telemetry_destination" {
  endpoint_url = "https://gateway.example.com"
  workspaces   = { all = {} }
}
```

<!-- schema generated by tfplugindocs -->
## Schema

### Required

- `endpoint_url` (String) The base URL of your collector's OTLP/HTTP endpoint, for example `https://gateway.example.com`.

The URL must use `https` and a hostname, not an IP address. The port, if given, must be 443. The URL must not contain a query string, a fragment, or a username and password. At most 2,048 characters.

A path prefix, such as `/otlp`, is allowed. Don't include the per-signal path (`/v1/traces`), because the API appends it on delivery. If your collector takes traces on another path, also set `traces.endpoint_url`.
- `workspaces` (Attributes) Which of the organization's workspaces the destination covers.

`all` covers every current and future workspace. `exclude` does the same but skips the ones you list. On Claude Platform on AWS, both apply to every Region.

A workspace added to or removed from the list outside Terraform shows in the plan, and the apply undoes that change, which can start or stop that workspace's export. If the list is managed outside Terraform, set `lifecycle { ignore_changes = [workspaces] }`. A configuration can list at most 100 workspaces; to cover more, use `all`, or `exclude` with the workspaces to leave out.

On Claude Platform on AWS, Terraform needs the `ListAccountTelemetryDestinationWorkspaces` action to read the list; without it, Terraform warns and does not see changes to the list. Terraform sees only the workspaces of your account and Region. An apply that replaces the destination or switches between `all`, `include`, and `exclude` can remove the others from the list, and the plan does not show that. (see [below for nested schema](#nestedatt--workspaces))

### Optional

> **NOTE**: [Write-only arguments](https://developer.hashicorp.com/terraform/language/resources/ephemeral#write-only-arguments) are supported in Terraform 1.11 and later.

- `betas` (List of String) Values to send in the `anthropic-beta` header, in addition to the provider's `betas`. Changing only this list updates the resource in place. If the API stops accepting a value, correct the list and run `terraform apply -refresh=false`.
- `display_name` (String) Human-readable name for the destination. Optional. 1 to 255 characters.
- `headers_wo` (Map of String, Sensitive, [Write-only](https://developer.hashicorp.com/terraform/language/resources/ephemeral#write-only-arguments)) Request headers that the API sends with every delivery, typically your collector's authentication header (for example `authorization`).

The API never returns the values. Reads show only `header_names`.

At most 20 headers. Names are at most 128 characters. Two names can't differ only in case. Values are printable ASCII, at most 4,096 characters, and can't begin or end with a space. Names and values together are at most 16,384 bytes.

Reserved names are rejected, for example `host`, `cookie`, `user-agent`, and names that start with `content-`, `proxy-`, `x-forwarded-`, or `anthropic-`. For this check, `_` in a name counts as `-`.

Terraform doesn't store the header values. To add, change or remove a header, change the configuration and also change `headers_wo_version`: the provider then sends every configured header and removes the others.

If you change the scheme, host, or port of `endpoint_url`, change `headers_wo_version` in the same apply, or replace the resource (`terraform apply -replace`). If you do not, the API removes all headers from the destination, `header_names` reads back empty, and the provider does not send the headers again until you change `headers_wo_version`.
- `headers_wo_version` (Number) Terraform never stores `headers_wo`, so it cannot tell when the value changes. Set this to any number and change it whenever `headers_wo` changes: a change sends the configured `headers_wo` to the API in place. It is not sent to the API itself.
- `traces` (Attributes) The settings for the traces that the destination receives. If you leave it out, every setting takes its default. (see [below for nested schema](#nestedatt--traces))

### Read-Only

- `created_at` (String) Time the destination was created.
- `delivery_health` (Attributes) The most recent delivery results for this destination. (see [below for nested schema](#nestedatt--delivery_health))
- `header_names` (List of String) Names of the registered request headers. Header values are write-only and are never returned.
- `id` (String) The unique ID of the destination (`tdst_...`).
- `state` (Attributes) Whether the destination receives deliveries.

Terraform does not change `state`. To enable a destination again after the API disables it, use the Console or the API. `terraform apply -replace` also gives an enabled destination, but it deletes the old one first, so export stops if the API refuses the new one. (see [below for nested schema](#nestedatt--state))
- `updated_at` (String) Time of the last change to the destination's configuration or state. Changes to `delivery_health` don't change it.

An update that sets a header value always changes it, even when the value is the same as before. Adding or removing a single workspace on the destination's list doesn't change it. An update that changes the list does.

<a id="nestedatt--workspaces"></a>
### Nested Schema for `workspaces`

Optional:

- `all` (Attributes) (see [below for nested schema](#nestedatt--workspaces--all))
- `exclude` (Attributes) (see [below for nested schema](#nestedatt--workspaces--exclude))
- `include` (Attributes) (see [below for nested schema](#nestedatt--workspaces--include))

<a id="nestedatt--workspaces--all"></a>
### Nested Schema for `workspaces.all`


<a id="nestedatt--workspaces--exclude"></a>
### Nested Schema for `workspaces.exclude`

Optional:

- `workspace_ids` (Set of String) The IDs of the workspaces on the destination's list (`wrkspc_...`), at most 100. Without IDs, `include` covers no workspace and `exclude` covers all of them. The order of the IDs does not count. An archived workspace can't be added. One already on the list can stay, but a replacement fails until you remove it from the configuration.


<a id="nestedatt--workspaces--include"></a>
### Nested Schema for `workspaces.include`

Optional:

- `workspace_ids` (Set of String) The IDs of the workspaces on the destination's list (`wrkspc_...`), at most 100. Without IDs, `include` covers no workspace and `exclude` covers all of them. The order of the IDs does not count. An archived workspace can't be added. One already on the list can stay, but a replacement fails until you remove it from the configuration.



<a id="nestedatt--traces"></a>
### Nested Schema for `traces`

Optional:

- `content_mode` (String) What the exported spans contain. Defaults to `metadata_only` on create.

On update, `null` sets `metadata_only`.

In Terraform, if you remove `content_mode` from the configuration, the destination keeps its current value, so a destination set to `content` keeps exporting content. To go back, set `content_mode = "metadata_only"` explicitly.

`content` adds model prompts, responses, and tool inputs and outputs.
Available values: "metadata_only", "content".
- `enabled` (Boolean) Whether the destination receives traces. Defaults to true on create. It cannot be null.

In Terraform, if you remove `enabled` from the configuration, the destination keeps its current value. To turn traces back on, set `enabled = true` explicitly.
- `endpoint_url` (String) The full URL of your collector's traces endpoint, for a collector that takes traces on a path other than `/v1/traces`. The API posts traces to it exactly as given and appends nothing.

The same rules as for the destination's `endpoint_url` apply, except that any path is allowed. It must have the same scheme, host, and port as the destination's `endpoint_url`. At most 2,048 characters.

On create, `null` is the same as leaving it out. On update, `null` removes it. The API then posts traces to the destination's `endpoint_url` with `/v1/traces` appended. A change of this URL alone keeps the registered headers.
- `max_content_bytes` (Number) The most bytes of content that one exported span can contain, from 1 up to the API's maximum. `null` sets no bound, so only the API's maximum applies.

On create, leaving it out is the same as `null`. The error for a value above the maximum states the maximum.


<a id="nestedatt--delivery_health"></a>
### Nested Schema for `delivery_health`

Read-Only:

- `traces` (Attributes) The most recent results of the deliveries of spans to this destination. (see [below for nested schema](#nestedatt--delivery_health--traces))

<a id="nestedatt--delivery_health--traces"></a>
### Nested Schema for `delivery_health.traces`

Read-Only:

- `last_error` (String) A message that describes the most recent failed delivery to the destination, or `null` if no delivery has failed yet.

Examples are `temporary DNS failure`, `TLS failure`, `timeout`, `connection failure`, `invalid address`, `HTTP error (status 503)`, and `redirect (status 301)`. The message is `invalid address` both for a hostname that doesn't exist and for an address that isn't publicly routable. It never contains the endpoint's response body, a header value, a network address, or TLS details.

`last_error` and `last_error_at` always change together. A later successful delivery doesn't clear them. If `last_success_at` is later than `last_error_at`, a delivery has succeeded since this failure.

See the [OpenTelemetry export guide](https://platform.claude.com/docs/en/manage-claude/opentelemetry/api#delivery-errors) to learn the likely cause of each error.
- `last_error_at` (String) Time of the failure that `last_error` describes. Changes together with `last_error`. Null until a delivery first fails.
- `last_success_at` (String) Time of the most recent successful delivery to the destination, or `null` if no delivery has succeeded yet.



<a id="nestedatt--state"></a>
### Nested Schema for `state`

Read-Only:

- `disabled` (Attributes) (see [below for nested schema](#nestedatt--state--disabled))
- `enabled` (Attributes) (see [below for nested schema](#nestedatt--state--enabled))

<a id="nestedatt--state--disabled"></a>
### Nested Schema for `state.disabled`

Read-Only:

- `reason` (Attributes) Whether a caller or the API disabled the destination and, when the API did, why. Read-only. (see [below for nested schema](#nestedatt--state--disabled--reason))

<a id="nestedatt--state--disabled--reason"></a>
### Nested Schema for `state.disabled.reason`

Read-Only:

- `caller` (Attributes) (see [below for nested schema](#nestedatt--state--disabled--reason--caller))
- `invalid_address` (Attributes) (see [below for nested schema](#nestedatt--state--disabled--reason--invalid_address))
- `redirect` (Attributes) (see [below for nested schema](#nestedatt--state--disabled--reason--redirect))
- `sustained_failure` (Attributes) (see [below for nested schema](#nestedatt--state--disabled--reason--sustained_failure))

<a id="nestedatt--state--disabled--reason--caller"></a>
### Nested Schema for `state.disabled.reason.caller`


<a id="nestedatt--state--disabled--reason--invalid_address"></a>
### Nested Schema for `state.disabled.reason.invalid_address`


<a id="nestedatt--state--disabled--reason--redirect"></a>
### Nested Schema for `state.disabled.reason.redirect`


<a id="nestedatt--state--disabled--reason--sustained_failure"></a>
### Nested Schema for `state.disabled.reason.sustained_failure`




<a id="nestedatt--state--enabled"></a>
### Nested Schema for `state.enabled`

## Import

Import is supported using the following syntax:

The [`terraform import` command](https://developer.hashicorp.com/terraform/cli/commands/import) can be used, for example:

```shell
terraform import anthropic_beta_telemetry_destination.example_beta_telemetry_destination '<destination_id>'
```
