---
# generated by https://github.com/hashicorp/terraform-plugin-docs
page_title: "anthropic_beta_tunnel Resource - Anthropic"
subcategory: ""
description: |-
  An MCP tunnel, which lets Anthropic reach MCP servers inside a private network. MCP server URLs whose host is a subdomain of the tunnel's domain go through it. A tunnel refuses MCP traffic until it has a certificate (anthropic_beta_tunnel_certificate).
  Use a workload identity federation token with the scope workspace:manage_tunnels or org:admin. The API refuses API keys and ant auth login logins. A tunnel belongs to the token's workspace. Tunnels work only for organizations that Anthropic has enabled.
  The tunnel's token is not an attribute, so Terraform does not store it. Get it from the Console or the API.
---

# anthropic_beta_tunnel (Resource)

An MCP tunnel, which lets Anthropic reach MCP servers inside a private network. MCP server URLs whose host is a subdomain of the tunnel's `domain` go through it. A tunnel refuses MCP traffic until it has a certificate (`anthropic_beta_tunnel_certificate`).

Use a workload identity federation token with the scope `workspace:manage_tunnels` or `org:admin`. The API refuses API keys and `ant auth login` logins. A tunnel belongs to the token's workspace. Tunnels work only for organizations that Anthropic has enabled.

The tunnel's token is not an attribute, so Terraform does not store it. Get it from the Console or the API.

## Example Usage

```terraform
resource "anthropic_beta_tunnel" "example_beta_tunnel" {
  display_name = "Internal MCP servers"
}
```

<!-- schema generated by tfplugindocs -->
## Schema

### Optional

- `betas` (List of String) Values to send in the `anthropic-beta` header, in addition to `mcp-tunnels-2026-06-22` (always sent) and the provider's `betas`. Changing only this list updates the resource in place. If the API stops accepting a value, correct the list and run `terraform apply -refresh=false`.
- `deletion_protection` (Boolean) Whether Terraform refuses to destroy or replace the tunnel, which archives it. Defaults to `true`. To destroy or replace it, set this to `false` and apply that change first.
- `display_name` (String) Optional human-readable name for the tunnel (1-255 characters).

Changing it replaces the tunnel: the new one has a new `id`, `domain` and token, and no certificates. `deletion_protection` refuses a replacement by default.
Cannot be updated in place: changing it replaces (destroys and re-creates) the resource.

### Read-Only

- `archived_at` (String) RFC 3339 datetime string indicating when the tunnel was archived. Null if it is not archived.
- `created_at` (String) RFC 3339 datetime string indicating when the tunnel was created.
- `domain` (String) Anthropic-assigned hostname for the tunnel. MCP server URLs whose host is a subdomain of this value are routed through the tunnel. Globally unique and never reused, even after the tunnel is archived.
- `id` (String) Unique identifier for the tunnel, prefixed with `tnl_`.

## Import

Import is supported using the following syntax:

The [`terraform import` command](https://developer.hashicorp.com/terraform/cli/commands/import) can be used, for example:

```shell
terraform import anthropic_beta_tunnel.example_beta_tunnel '<tunnel_id>'
```
