---
# generated by https://github.com/hashicorp/terraform-plugin-docs
page_title: "anthropic_beta_tunnel_certificate Resource - Anthropic"
subcategory: ""
description: |-
  A CA certificate attached to a tunnel. The server certificate of the gateway in your network must chain to it. A tunnel holds at most two certificates that are not archived, so that one can replace the other without a gap.
  The API accepts the same credentials and organizations as for anthropic_beta_tunnel.
---

# anthropic_beta_tunnel_certificate (Resource)

A CA certificate attached to a tunnel. The server certificate of the gateway in your network must chain to it. A tunnel holds at most two certificates that are not archived, so that one can replace the other without a gap.

The API accepts the same credentials and organizations as for `anthropic_beta_tunnel`.

## Example Usage

```terraform
variable "tunnel_ca_pem" {
  type        = string
  description = "PEM of the CA certificate that your gateway's server certificate chains to."
}

resource "anthropic_beta_tunnel_certificate" "example_beta_tunnel_certificate" {
  tunnel_id          = anthropic_beta_tunnel.example_beta_tunnel.id
  ca_certificate_pem = var.tunnel_ca_pem

  # When the certificate changes, register the new one before archiving the old one.
  lifecycle {
    create_before_destroy = true
  }
}
```

<!-- schema generated by tfplugindocs -->
## Schema

### Required

- `ca_certificate_pem` (String) PEM-encoded X.509 CA certificate. Must contain exactly one certificate and no private-key material. Maximum 8KB.

A tunnel with no certificate refuses MCP traffic, so set `lifecycle { create_before_destroy = true }` to replace its only certificate without a gap.
Changing it to a different certificate replaces (destroys and re-creates) the resource.
- `tunnel_id` (String) ID of the tunnel (`tnl_...`).
Cannot be updated in place: changing it replaces (destroys and re-creates) the resource.

### Optional

- `betas` (List of String) Values to send in the `anthropic-beta` header, in addition to `mcp-tunnels-2026-06-22` (always sent) and the provider's `betas`. Changing only this list updates the resource in place. If the API stops accepting a value, correct the list and run `terraform apply -refresh=false`.

### Read-Only

- `archived_at` (String) RFC 3339 datetime string indicating when the certificate was archived. Null if it is still in the trusted set.
- `created_at` (String) RFC 3339 datetime string indicating when the certificate was registered.
- `expires_at` (String) RFC 3339 datetime string indicating when the certificate expires, or `null` if it does not expire.
- `fingerprint` (String) Lowercase hex SHA-256 fingerprint of the certificate's DER encoding.
- `id` (String) Unique identifier for the certificate, prefixed with `tcrt_`.

## Import

Import is supported using the following syntax:

The [`terraform import` command](https://developer.hashicorp.com/terraform/cli/commands/import) can be used, for example:

```shell
terraform import anthropic_beta_tunnel_certificate.example_beta_tunnel_certificate '<tunnel_id>/<certificate_id>'
```
