---
# generated by https://github.com/hashicorp/terraform-plugin-docs
page_title: "anthropic_beta_vault Resource - Anthropic"
subcategory: ""
description: |-
  A vault that stores credentials for use by agents during sessions.
---

# anthropic_beta_vault (Resource)

A vault that stores credentials for use by agents during sessions.

## Example Usage

```terraform
resource "anthropic_beta_vault" "example_beta_vault" {
  display_name = "Example vault"
  metadata     = { environment = "production" }
}
```

<!-- schema generated by tfplugindocs -->
## Schema

### Required

- `display_name` (String) Human-readable name for the vault. 1-255 characters.

### Optional

- `betas` (List of String) Values to send in the `anthropic-beta` header, in addition to `managed-agents-2026-04-01` (always sent) and the provider's `betas`. Changing only this list updates the resource in place. If the API stops accepting a value, correct the list and run `terraform apply -refresh=false`.
- `deletion_protection` (Boolean) Whether Terraform refuses to destroy or replace the vault, which deletes it. Defaults to `true`. To destroy or replace it, set this to `false` and apply that change first.
- `metadata` (Map of String) Arbitrary key-value metadata to attach to the vault. Maximum 16 pairs, keys up to 64 chars, values up to 512 chars.

### Read-Only

- `archived_at` (String) When the vault was archived. Null if not archived.
- `created_at` (String) A timestamp in RFC 3339 format
- `id` (String) The unique ID of the vault (`vlt_...`).
- `updated_at` (String) A timestamp in RFC 3339 format

## Import

Import is supported using the following syntax:

The [`terraform import` command](https://developer.hashicorp.com/terraform/cli/commands/import) can be used, for example:

```shell
terraform import anthropic_beta_vault.example_beta_vault '<vault_id>'
```
