---
# generated by https://github.com/hashicorp/terraform-plugin-docs
page_title: "anthropic_beta_vault_credential Resource - Anthropic"
subcategory: ""
description: |-
  A credential stored in a vault. Sensitive fields are never returned in responses.
  Write-only arguments are never stored in Terraform state or shown in plan output, and setting one needs Terraform 1.11 or later. Terraform cannot see when a write-only value changes, so to send a new value, also change the argument's _wo_version companion.
---

# anthropic_beta_vault_credential (Resource)

A credential stored in a vault. Sensitive fields are never returned in responses.

Write-only arguments are never stored in Terraform state or shown in plan output, and setting one needs Terraform 1.11 or later. Terraform cannot see when a write-only value changes, so to send a new value, also change the argument's `_wo_version` companion.

## Example Usage

```terraform
resource "anthropic_beta_vault_credential" "example_beta_vault_credential" {
  vault_id = anthropic_beta_vault.example_beta_vault.id
  auth = {
    static_bearer = {
      token_wo         = "bearer_exampletoken"
      token_wo_version = 1
      mcp_server_url   = "https://example-server.modelcontextprotocol.io/sse"
    }
  }
  display_name = "Example credential"
  metadata     = { environment = "production" }
}
```

<!-- schema generated by tfplugindocs -->
## Schema

### Required

- `auth` (Attributes) Authentication configuration for the credential. (see [below for nested schema](#nestedatt--auth))
- `vault_id` (String) Identifier of the vault to create the credential in.
Cannot be updated in place: changing it replaces (destroys and re-creates) the resource.

### Optional

- `betas` (List of String) Values to send in the `anthropic-beta` header, in addition to `managed-agents-2026-04-01` (always sent) and the provider's `betas`. Changing only this list updates the resource in place. If the API stops accepting a value, correct the list and run `terraform apply -refresh=false`.
- `display_name` (String) Human-readable name for the credential. Up to 255 characters.
- `metadata` (Map of String) Arbitrary key-value metadata to attach to the credential. Maximum 16 pairs, keys up to 64 chars, values up to 512 chars.

### Read-Only

- `archived_at` (String) When the credential was archived. Null if not archived.
- `created_at` (String) A timestamp in RFC 3339 format
- `id` (String) The unique ID of the credential (`vcrd_...`).
- `updated_at` (String) A timestamp in RFC 3339 format

<a id="nestedatt--auth"></a>
### Nested Schema for `auth`

Optional:

- `environment_variable` (Attributes) (see [below for nested schema](#nestedatt--auth--environment_variable))
- `mcp_oauth` (Attributes) (see [below for nested schema](#nestedatt--auth--mcp_oauth))
- `static_bearer` (Attributes) (see [below for nested schema](#nestedatt--auth--static_bearer))

<a id="nestedatt--auth--environment_variable"></a>
### Nested Schema for `auth.environment_variable`

Optional:

- `injection_location` (Attributes) Where in the outbound request the secret value may be substituted. (see [below for nested schema](#nestedatt--auth--environment_variable--injection_location))
- `networking` (Attributes) Outbound hosts the secret value is substituted on. (see [below for nested schema](#nestedatt--auth--environment_variable--networking))
- `secret_name` (String) Name of the environment variable. Immutable after create.
Cannot be updated in place: changing it replaces (destroys and re-creates) the resource.
- `secret_value_wo` (String, Sensitive, [Write-only](https://developer.hashicorp.com/terraform/language/resources/ephemeral#write-only-arguments)) The secret to substitute into the agent's outbound requests. It's write-only and never returned in responses.
- `secret_value_wo_version` (Number) Terraform never stores `secret_value_wo`, so it cannot tell when the value changes. Set this to any number and change it whenever `secret_value_wo` changes: a change sends the configured `secret_value_wo` to the API in place. It is not sent to the API itself.

<a id="nestedatt--auth--environment_variable--injection_location"></a>
### Nested Schema for `auth.environment_variable.injection_location`

Optional:

- `body` (Boolean) Substitute when the placeholder appears in the request body. Defaults to `false` when `header` is `true`.
- `header` (Boolean) Substitute when the placeholder appears in a request header value. Defaults to `false` when `body` is `true`.


<a id="nestedatt--auth--environment_variable--networking"></a>
### Nested Schema for `auth.environment_variable.networking`

Optional:

- `limited` (Attributes) (see [below for nested schema](#nestedatt--auth--environment_variable--networking--limited))
- `unrestricted` (Attributes) (see [below for nested schema](#nestedatt--auth--environment_variable--networking--unrestricted))

<a id="nestedatt--auth--environment_variable--networking--limited"></a>
### Nested Schema for `auth.environment_variable.networking.limited`

Optional:

- `allowed_hosts` (List of String) The destination hosts of the outbound requests that the credential's secret is substituted into.

Each entry is a bare hostname (`api.example.com`), an IPv4 address (`192.0.2.1`), or a `*.` wildcard (`*.example.com`). URLs, ports, paths, and IPv6 addresses aren't accepted. The list can have up to 16 entries.


<a id="nestedatt--auth--environment_variable--networking--unrestricted"></a>
### Nested Schema for `auth.environment_variable.networking.unrestricted`




<a id="nestedatt--auth--mcp_oauth"></a>
### Nested Schema for `auth.mcp_oauth`

Optional:

- `access_token_wo` (String, Sensitive, [Write-only](https://developer.hashicorp.com/terraform/language/resources/ephemeral#write-only-arguments)) The OAuth access token to send to the MCP server.
- `access_token_wo_version` (Number) Terraform never stores `access_token_wo`, so it cannot tell when the value changes. Set this to any number and change it whenever `access_token_wo` changes: a change sends the configured `access_token_wo` to the API in place. It is not sent to the API itself.
- `expires_at` (String) When `access_token_wo` expires, in RFC 3339.

Must be in the future.

When you change `access_token_wo`, set `expires_at` to the new token's expiry too, or the new token keeps the old expiry.
- `mcp_server_url` (String, Sensitive) URL of the MCP server this credential authenticates against.
Cannot be updated in place: changing it replaces (destroys and re-creates) the resource.
- `refresh` (Attributes) Refresh token configuration, if the credential supports token refresh.
Cannot be added or removed in place: configuring or removing it replaces (destroys and re-creates) the resource. (see [below for nested schema](#nestedatt--auth--mcp_oauth--refresh))

<a id="nestedatt--auth--mcp_oauth--refresh"></a>
### Nested Schema for `auth.mcp_oauth.refresh`

Required:

- `client_id` (String) The OAuth client ID to use when refreshing the access token. It can't be changed after the credential is created.
Cannot be updated in place: changing it replaces (destroys and re-creates) the resource.
- `refresh_token_wo` (String, Sensitive, [Write-only](https://developer.hashicorp.com/terraform/language/resources/ephemeral#write-only-arguments)) The OAuth refresh token that the API uses to get a new access token when the current one expires.
- `token_endpoint` (String, Sensitive) Token endpoint URL used to refresh the access token.
Cannot be updated in place: changing it replaces (destroys and re-creates) the resource.
- `token_endpoint_auth` (Attributes) (see [below for nested schema](#nestedatt--auth--mcp_oauth--refresh--token_endpoint_auth))

Optional:

- `refresh_token_wo_version` (Number) Terraform never stores `refresh_token_wo`, so it cannot tell when the value changes. Set this to any number and change it whenever `refresh_token_wo` changes: a change sends the configured `refresh_token_wo` to the API in place. It is not sent to the API itself.
- `resource` (String) OAuth resource indicator.
Cannot be updated in place: changing it replaces (destroys and re-creates) the resource.
- `scope` (String) OAuth scope for the refresh request.

<a id="nestedatt--auth--mcp_oauth--refresh--token_endpoint_auth"></a>
### Nested Schema for `auth.mcp_oauth.refresh.token_endpoint_auth`

Optional:

- `client_secret_basic` (Attributes) Cannot be added or removed in place: configuring or removing it replaces (destroys and re-creates) the resource. (see [below for nested schema](#nestedatt--auth--mcp_oauth--refresh--token_endpoint_auth--client_secret_basic))
- `client_secret_post` (Attributes) Cannot be added or removed in place: configuring or removing it replaces (destroys and re-creates) the resource. (see [below for nested schema](#nestedatt--auth--mcp_oauth--refresh--token_endpoint_auth--client_secret_post))
- `none` (Attributes) Cannot be updated in place: changing it replaces (destroys and re-creates) the resource. (see [below for nested schema](#nestedatt--auth--mcp_oauth--refresh--token_endpoint_auth--none))

<a id="nestedatt--auth--mcp_oauth--refresh--token_endpoint_auth--client_secret_basic"></a>
### Nested Schema for `auth.mcp_oauth.refresh.token_endpoint_auth.client_secret_basic`

Optional:

- `client_secret_wo` (String, Sensitive, [Write-only](https://developer.hashicorp.com/terraform/language/resources/ephemeral#write-only-arguments)) The OAuth client secret, sent to `token_endpoint` with HTTP Basic authentication.
- `client_secret_wo_version` (Number) Terraform never stores `client_secret_wo`, so it cannot tell when the value changes. Set this to any number and change it whenever `client_secret_wo` changes: a change sends the configured `client_secret_wo` to the API in place. It is not sent to the API itself.


<a id="nestedatt--auth--mcp_oauth--refresh--token_endpoint_auth--client_secret_post"></a>
### Nested Schema for `auth.mcp_oauth.refresh.token_endpoint_auth.client_secret_post`

Optional:

- `client_secret_wo` (String, Sensitive, [Write-only](https://developer.hashicorp.com/terraform/language/resources/ephemeral#write-only-arguments)) The OAuth client secret, sent to `token_endpoint` in the POST body.
- `client_secret_wo_version` (Number) Terraform never stores `client_secret_wo`, so it cannot tell when the value changes. Set this to any number and change it whenever `client_secret_wo` changes: a change sends the configured `client_secret_wo` to the API in place. It is not sent to the API itself.


<a id="nestedatt--auth--mcp_oauth--refresh--token_endpoint_auth--none"></a>
### Nested Schema for `auth.mcp_oauth.refresh.token_endpoint_auth.none`





<a id="nestedatt--auth--static_bearer"></a>
### Nested Schema for `auth.static_bearer`

Optional:

- `mcp_server_url` (String, Sensitive) URL of the MCP server this credential authenticates against.
Cannot be updated in place: changing it replaces (destroys and re-creates) the resource.
- `token_wo` (String, Sensitive, [Write-only](https://developer.hashicorp.com/terraform/language/resources/ephemeral#write-only-arguments)) The static bearer token to send to the MCP server, such as an API key or personal access token.
- `token_wo_version` (Number) Terraform never stores `token_wo`, so it cannot tell when the value changes. Set this to any number and change it whenever `token_wo` changes: a change sends the configured `token_wo` to the API in place. It is not sent to the API itself.

## Import

Import is supported using the following syntax:

The [`terraform import` command](https://developer.hashicorp.com/terraform/cli/commands/import) can be used, for example:

```shell
terraform import anthropic_beta_vault_credential.example_beta_vault_credential '<vault_id>/<credential_id>'
```
