---
# generated by https://github.com/hashicorp/terraform-plugin-docs
page_title: "anthropic_beta_workspace Resource - Anthropic"
subcategory: ""
description: |-
  A workspace, with the arguments that are still in beta. It's the same workspace that anthropic_workspace manages. This type adds inference_data_privacy, which attaches External Storage. Manage a workspace with one of the two types, not both.
  To move a workspace here from anthropic_workspace, add a removed block with lifecycle { destroy = false } for the old address and an import block for the new one. Before Terraform 1.7, run terraform state rm on the old address and terraform import on the new one. Changing only the type in the resource block doesn't move it. That plan fails while deletion_protection is on, and otherwise archives the workspace and creates another.
---

# anthropic_beta_workspace (Resource)

A workspace, with the arguments that are still in beta. It's the same workspace that `anthropic_workspace` manages. This type adds `inference_data_privacy`, which attaches External Storage. Manage a workspace with one of the two types, not both.

To move a workspace here from `anthropic_workspace`, add a `removed` block with `lifecycle { destroy = false }` for the old address and an `import` block for the new one. Before Terraform 1.7, run `terraform state rm` on the old address and `terraform import` on the new one. Changing only the type in the `resource` block doesn't move it. That plan fails while `deletion_protection` is on, and otherwise archives the workspace and creates another.

## Example Usage

```terraform
resource "anthropic_beta_workspace" "example_beta_workspace" {
  name          = "Workspace Name"
  display_color = "#6C5BB9"
  betas         = ["efs-2026-10-01"]
  tags = {
    env  = "prod"
    team = "platform"
  }
  inference_data_privacy = {
    safeguards_storage = {
      external = {
        external_storage_id = anthropic_beta_external_storage.example_beta_external_storage.id
      }
    }
  }
}
```

<!-- schema generated by tfplugindocs -->
## Schema

### Required

- `name` (String) Name of the Workspace.

### Optional

- `betas` (List of String) Values to send in the `anthropic-beta` header, in addition to the provider's `betas`. Changing only this list updates the resource in place. If the API stops accepting a value, correct the list and run `terraform apply -refresh=false`.
- `data_residency` (Attributes) Data residency configuration for the workspace. If omitted, defaults to `workspace_geo: "us"`, `allowed_inference_geos: "unrestricted"`, and `default_inference_geo: "global"`.
Removing it from the configuration keeps the current value. (see [below for nested schema](#nestedatt--data_residency))
- `deletion_protection` (Boolean) Whether Terraform refuses to destroy or replace the workspace, which archives it. Defaults to `true`. To destroy or replace it, set this to `false` and apply that change first.
- `display_color` (String) Hex color code representing the Workspace in the Anthropic Console.
- `external_key_id` (String) ID of the customer-managed encryption key (CMEK) configuration to use for this
Workspace. Setting this field requires CMEK to be enabled for your
organization. When set, data stored for this Workspace is encrypted with the
referenced key. Create key configurations with the External Keys API. On
Claude Platform on AWS the value for an AWS KMS key is the key's ARN, and your
organization's own key must be a single-Region key in the same Region as the
Workspace. If that key is outside the Workspace's AWS account, it can be attached
only by updating an active Workspace. On that platform the key is validated
against this Workspace when it is attached, so a key-policy problem is reported
as an error on this request. This field is write-once: once a key is attached to
a Workspace it cannot be detached or replaced. To rotate key material, rotate
the underlying key on your cloud KMS; the `external_key_id` stays the same.

To use a different value, create a new workspace, as another `anthropic_beta_workspace` resource, and move over to it. A value that is not known until apply, such as the `id` of a resource that the same plan creates, passes the plan. If it turns out to be different, the apply fails and the workspace stays as it is.

A workspace and its key must have the same user profile, or both have none.
This value cannot be changed once it is set: a plan that changes it fails.
- `inference_data_privacy` (Attributes) Where the Workspace's retained inference data and transcript copies go, and whether Anthropic's human review applies.

To use this argument, put `efs-2026-10-01` in `betas`. Without it, an apply that sets this argument fails, and Terraform reads no value for it.

Anthropic must have enabled your organization for External Storage before you set `transcripts_storage` or an `external` `safeguards_storage`, and for human review control before you set `human_review`. Otherwise the apply fails with a 400.

To set this field, use an OAuth token or an API key that belongs to a user or a service account. An Admin API key can only set `safeguards_storage` to `none`, and only if the organization is on zero data retention and the change doesn't detach storage.

To attach External Storage, write `safeguards_storage = { external = { external_storage_id = "estrg_..." } }`. `transcripts_storage` takes the same form, and you can set either alone. To detach, set the member to `{ internal = {} }`. With zero data retention, set `safeguards_storage` to `{ none = {} }` instead. An attach or a detach takes effect some time after the apply.

Terraform manages only the members that you set. If you take a member or the whole block out of the configuration, the workspace keeps the values it has, and Terraform plans no change. (see [below for nested schema](#nestedatt--inference_data_privacy))
- `tags` (Map of String) User-defined tags as string key-value pairs. Keys may not begin with `anthropic`.
- `user_profile_id` (String) ID of a user profile to attach to the Workspace. Every inference request through the Workspace must then name this user profile; the API rejects a request that names none or a different one. The user profile can't be replaced or removed later, and it can't be deleted until every Workspace that has it is archived.

To use a different value, create a new workspace, as another `anthropic_beta_workspace` resource, and move over to it. A value that is not known until apply, such as the `id` of a resource that the same plan creates, passes the plan. If it turns out to be different, the apply fails and the workspace stays as it is.

A workspace and its key must have the same user profile, or both have none.
This value cannot be changed once it is set: a plan that changes it fails.

### Read-Only

- `archived_at` (String) RFC 3339 datetime string indicating when the Workspace was archived, or `null` if the Workspace is not archived.
- `compartment_id` (String) Identifier for this Workspace's encryption compartment. When you configure an
AWS KMS customer-managed encryption key (CMEK) that isn't bound to a user
profile, reference this value in your KMS key-policy condition so the key is
scoped to this compartment. On GCP and Azure, Anthropic enforces the compartment
binding automatically; you do not need to reference this value in your key
configuration. See the CMEK integration guide for the required key
configuration; unless your organization is on Claude Platform on AWS, it
includes a separate value used during key validation. On Claude Platform on AWS
there is no separate validation value: your organization's own key is validated
against this Workspace's own value when it is attached, so if its key policy
uses the compartment condition, add this value to it before attaching the key.
- `created_at` (String) RFC 3339 datetime string indicating when the Workspace was created.
- `id` (String) ID of the Workspace.

<a id="nestedatt--data_residency"></a>
### Nested Schema for `data_residency`

Optional:

- `allowed_inference_geos` (List of String) Permitted inference geo values. Defaults to 'unrestricted' if omitted, which allows all geos. Use the string 'unrestricted' to allow all geos, or a list of specific geos.
Here the API value "unrestricted" is the one-element list `["unrestricted"]`.
Removing it from the configuration keeps the current value.
- `default_inference_geo` (String) Default inference geo applied when requests omit the parameter. Defaults to 'global' if omitted. Must be a member of `allowed_inference_geos` unless `allowed_inference_geos` is `"unrestricted"`.
Available values: "global", "us".
Removing it from the configuration keeps the current value.
- `workspace_geo` (String) Geographic region for workspace data storage. Immutable after creation. Defaults to 'us' if omitted.
Available values: "us".
This value can only be set when the resource is created: a plan that changes it fails.


<a id="nestedatt--inference_data_privacy"></a>
### Nested Schema for `inference_data_privacy`

Optional:

- `human_review` (Attributes) Whether Anthropic's human review applies to the Workspace. `disabled` needs Anthropic's approval. If you leave this argument out, a new workspace gets `enabled` and an existing workspace keeps the value it has. (see [below for nested schema](#nestedatt--inference_data_privacy--human_review))
- `safeguards_storage` (Attributes) Where the data Anthropic's safeguards systems retain for the Workspace goes. `external` sends it, once the attach takes effect, to the External Storage that `external_storage_id` names. `internal` means no External Storage: it goes to Anthropic's storage or, on a cloud provider's platform, to that provider's storage. Organizations with zero data retention must use the Console to change to `internal`. For these organizations, `none` turns retention off and detaches this field's External Storage, while changing to `external` turns retention on. If an existing Workspace can't change to `external`, create a new one with that storage. If you leave this argument out, a new workspace gets `internal` (`none` with zero data retention) and an existing workspace keeps the value it has. (see [below for nested schema](#nestedatt--inference_data_privacy--safeguards_storage))
- `transcripts_storage` (Attributes) Where copies of the Workspace's transcripts and its cases (Anthropic's safety findings about those transcripts) go. `external` sends them, once the attach takes effect, to the External Storage that `external_storage_id` names. `internal` means no External Storage, so no copies are made. If you leave this argument out, a new workspace gets `internal` and an existing workspace keeps the value it has. (see [below for nested schema](#nestedatt--inference_data_privacy--transcripts_storage))

<a id="nestedatt--inference_data_privacy--human_review"></a>
### Nested Schema for `inference_data_privacy.human_review`

Optional:

- `type` (String) Available values: "disabled", "enabled".


<a id="nestedatt--inference_data_privacy--safeguards_storage"></a>
### Nested Schema for `inference_data_privacy.safeguards_storage`

Optional:

- `external` (Attributes) (see [below for nested schema](#nestedatt--inference_data_privacy--safeguards_storage--external))
- `internal` (Attributes) (see [below for nested schema](#nestedatt--inference_data_privacy--safeguards_storage--internal))
- `none` (Attributes) (see [below for nested schema](#nestedatt--inference_data_privacy--safeguards_storage--none))

<a id="nestedatt--inference_data_privacy--safeguards_storage--external"></a>
### Nested Schema for `inference_data_privacy.safeguards_storage.external`

Optional:

- `external_storage_id` (String) The External Storage ID, which starts with `estrg_`. Through Claude Platform on AWS, storage whose `provider_config.type` is `aws` has its bucket ARN as its ID instead: `arn:<partition>:s3:::<bucket_name>`, where `<partition>` is the partition of the bucket's region.


<a id="nestedatt--inference_data_privacy--safeguards_storage--internal"></a>
### Nested Schema for `inference_data_privacy.safeguards_storage.internal`


<a id="nestedatt--inference_data_privacy--safeguards_storage--none"></a>
### Nested Schema for `inference_data_privacy.safeguards_storage.none`



<a id="nestedatt--inference_data_privacy--transcripts_storage"></a>
### Nested Schema for `inference_data_privacy.transcripts_storage`

Optional:

- `external` (Attributes) (see [below for nested schema](#nestedatt--inference_data_privacy--transcripts_storage--external))
- `internal` (Attributes) (see [below for nested schema](#nestedatt--inference_data_privacy--transcripts_storage--internal))
- `none` (Attributes) (see [below for nested schema](#nestedatt--inference_data_privacy--transcripts_storage--none))

<a id="nestedatt--inference_data_privacy--transcripts_storage--external"></a>
### Nested Schema for `inference_data_privacy.transcripts_storage.external`

Optional:

- `external_storage_id` (String) The External Storage ID, which starts with `estrg_`. Through Claude Platform on AWS, storage whose `provider_config.type` is `aws` has its bucket ARN as its ID instead: `arn:<partition>:s3:::<bucket_name>`, where `<partition>` is the partition of the bucket's region.


<a id="nestedatt--inference_data_privacy--transcripts_storage--internal"></a>
### Nested Schema for `inference_data_privacy.transcripts_storage.internal`


<a id="nestedatt--inference_data_privacy--transcripts_storage--none"></a>
### Nested Schema for `inference_data_privacy.transcripts_storage.none`

## Import

Import is supported using the following syntax:

The [`terraform import` command](https://developer.hashicorp.com/terraform/cli/commands/import) can be used, for example:

```shell
terraform import anthropic_beta_workspace.example_beta_workspace '<workspace_id>'
```
