---
# generated by https://github.com/hashicorp/terraform-plugin-docs
page_title: "anthropic_compliance_settings Resource - Anthropic"
subcategory: ""
description: |-
  Whether the Compliance API is turned on for the organization.
  Destroying this resource removes it from the Terraform state but does not change it in the API. To turn the Compliance API off, apply state = { disabled = {} } before you remove the resource.
---

# anthropic_compliance_settings (Resource)

Whether the Compliance API is turned on for the organization.

Destroying this resource removes it from the Terraform state but does not change it in the API. To turn the Compliance API off, apply `state = { disabled = {} }` before you remove the resource.

## Example Usage

```terraform
resource "anthropic_compliance_settings" "example_compliance_settings" {
  state = { enabled = {} }
}
```

<!-- schema generated by tfplugindocs -->
## Schema

### Required

- `state` (Attributes) Turns the Compliance API on or off. Turning it off stops activity recording, and missed events can't be recovered. (see [below for nested schema](#nestedatt--state))

<a id="nestedatt--state"></a>
### Nested Schema for `state`

Optional:

- `disabled` (Attributes) (see [below for nested schema](#nestedatt--state--disabled))
- `enabled` (Attributes) (see [below for nested schema](#nestedatt--state--enabled))

<a id="nestedatt--state--disabled"></a>
### Nested Schema for `state.disabled`


<a id="nestedatt--state--enabled"></a>
### Nested Schema for `state.enabled`
