---
# generated by https://github.com/hashicorp/terraform-plugin-docs
page_title: "anthropic_external_key Resource - Anthropic"
subcategory: ""
description: |-
  CMEK external key config belonging to the caller's organization.
  Configs are organization-scoped. Workspaces attach to a config; once any
  workspace references it, the provider fields become effectively immutable
  (existing encrypted data needs the config for decrypt).
---

# anthropic_external_key (Resource)

CMEK external key config belonging to the caller's organization.

Configs are organization-scoped. Workspaces attach to a config; once any
workspace references it, the provider fields become effectively immutable
(existing encrypted data needs the config for decrypt).

## Example Usage

```terraform
resource "anthropic_external_key" "example_external_key" {
  provider_config = {
    aws = {
      kms_arn = "arn:aws:kms:us-east-1:111122223333:key/abcd1234-5678-90ab-cdef-000011112222"
    }
  }
}
```

<!-- schema generated by tfplugindocs -->
## Schema

### Required

- `provider_config` (Attributes) KMS provider identity and auth coordinates.

It can be changed only while no workspace, active or archived, has this key as its `external_key_id`. After that the plan still shows an update, but the API refuses it and the apply fails. A Google Cloud key's provider and `key_name` can never be changed.

On Claude Platform on AWS (`platform = "aws"`), a change replaces the key instead. (see [below for nested schema](#nestedatt--provider_config))

### Optional

- `display_name` (String) Human-friendly display name.
- `geo` (String) Data residency geo. Only `us` is supported.

It can be changed only while no workspace, active or archived, has this key as its `external_key_id`. After that the plan still shows an update, but the API refuses it and the apply fails.
Available values: "us".
- `user_profile_id` (String) ID of a user profile to bind the key to. A user profile represents one of your customers: bind a customer's key to that customer's user profile. A key bound to a user profile can only be attached to a Workspace that has the same user profile, and the binding cannot be changed later. Omit this field only for your organization's own key, never a customer's. A key created without a user profile ID can't be attached to a Workspace that has a user profile, and you can't add one to the key later.

Changing it replaces the key, and the API refuses to delete a key that a workspace, active or archived, has as its `external_key_id`. For such a key the plan still shows a replacement, but the apply fails at the delete, and the key and the workspace stay as they are. For another user profile, declare another `anthropic_external_key` resource.
Cannot be updated in place: changing it replaces (destroys and re-creates) the resource.

### Read-Only

- `attachment` (Attributes) Whether any workspace uses this config to encrypt its data — counting live and archived workspaces (an archived workspace's data remains encrypted under the config), excluding deleted ones. Only an attached config is used by the encryption path; an `unattached` config is inert and can be deleted. (see [below for nested schema](#nestedatt--attachment))
- `created_at` (String)
- `id` (String) Identifier of the external key config: a tagged ID prefixed `ekey_`, or, on Claude Platform on AWS, an AWS KMS key's ARN.
- `updated_at` (String)

<a id="nestedatt--provider_config"></a>
### Nested Schema for `provider_config`

Optional:

- `aws` (Attributes) (see [below for nested schema](#nestedatt--provider_config--aws))
- `azure` (Attributes) (see [below for nested schema](#nestedatt--provider_config--azure))
- `gcp` (Attributes) (see [below for nested schema](#nestedatt--provider_config--gcp))

<a id="nestedatt--provider_config--aws"></a>
### Nested Schema for `provider_config.aws`

Optional:

- `kms_arn` (String) Full ARN of the AWS KMS key. On Claude Platform on AWS, alias ARNs are rejected, and your organization's own key must be a single-Region key.
- `region` (String) AWS region. Derived from `kms_arn` if omitted.


<a id="nestedatt--provider_config--azure"></a>
### Nested Schema for `provider_config.azure`

Optional:

- `client_id` (String) Azure AD application (client) ID. Omit to use Anthropic's multitenant app. Provide only if using a single-tenant app registration in the customer's directory.
- `key_name` (String) Name of the key within the vault.
- `tenant_id` (String) Azure AD tenant ID.
- `vault_uri` (String) Key Vault data-plane URI — `https://{vault-name}.vault.azure.net` or `https://{hsm-name}.managedhsm.azure.net`.


<a id="nestedatt--provider_config--gcp"></a>
### Nested Schema for `provider_config.gcp`

Optional:

- `key_name` (String) Full resource name of the Cloud KMS key.



<a id="nestedatt--attachment"></a>
### Nested Schema for `attachment`

Read-Only:

- `attached` (Attributes) (see [below for nested schema](#nestedatt--attachment--attached))
- `unattached` (Attributes) (see [below for nested schema](#nestedatt--attachment--unattached))

<a id="nestedatt--attachment--attached"></a>
### Nested Schema for `attachment.attached`


<a id="nestedatt--attachment--unattached"></a>
### Nested Schema for `attachment.unattached`

## Import

Import is supported using the following syntax:

The [`terraform import` command](https://developer.hashicorp.com/terraform/cli/commands/import) can be used, for example:

```shell
terraform import anthropic_external_key.example_external_key '<external_key_id>'
```
