---
# generated by https://github.com/hashicorp/terraform-plugin-docs
page_title: "anthropic_federation_issuer Resource - Anthropic"
subcategory: ""
description: |-
  Registered external OIDC identity provider.
  Records an external IdP the organization trusts for the RFC 7523
  jwt-bearer grant. The issuer_url must match the JWT iss claim exactly.
---

# anthropic_federation_issuer (Resource)

Registered external OIDC identity provider.

Records an external IdP the organization trusts for the RFC 7523
jwt-bearer grant. The `issuer_url` must match the JWT `iss` claim exactly.

## Example Usage

```terraform
resource "anthropic_federation_issuer" "example_federation_issuer" {
  issuer_url = "https://token.actions.githubusercontent.com"
  name       = "github-actions"
}
```

<!-- schema generated by tfplugindocs -->
## Schema

### Required

- `issuer_url` (String) The `iss` claim value to match against.
- `name` (String) Slug identifier (lowercase, digits, hyphens). Unique within the organization; a duplicate name returns 409.

### Optional

- `check_jti` (Boolean) Whether the jwt-bearer exchange enforces JTI single-use (replay protection) for tokens from this issuer. Defaults to true. Applies only to assertions carrying a `jti` claim; tokens without one are accepted without single-use enforcement.
Removing it from the configuration keeps the current value.
- `deletion_protection` (Boolean) Whether Terraform refuses to destroy or replace the federation issuer, which archives it. Defaults to `true`. To destroy or replace it, set this to `false` and apply that change first.
- `jwks` (Attributes) How signing keys are obtained. Defaults to OIDC discovery.
Removing it from the configuration keeps the current value. (see [below for nested schema](#nestedatt--jwks))
- `max_jwt_lifetime_seconds` (Number) Maximum allowed iat→exp spread for assertions from this issuer (1-176400 seconds, i.e. up to 49h). Defaults to 3600 (1h). Assertions must carry both `iat` and `exp`; a missing `iat` is rejected.
Removing it from the configuration keeps the current value.

### Read-Only

- `archived_at` (String) If set, all rules referencing this issuer reject token exchange.
- `archived_by_actor_id` (String) Tagged ID (`user_`/`svac_`) of the actor that archived this issuer.
- `created_at` (String) When this issuer was created.
- `created_by_actor_id` (String) Tagged ID (`user_`/`svac_`) of the actor that created this issuer.
- `id` (String) Tagged ID of the federation issuer.
- `jwks_polling_disabled_at` (String) If set, Anthropic's JWKS poller has paused polling for this issuer after repeated fetch failures. Re-enable by sending `jwks_polling_disabled: false` via the issuer update endpoint (POST) once the upstream JWKS endpoint is fixed. An OAuth caller cannot send this when the issuer backs a rule with any scope other than `workspace:developer` or `workspace:inference`; use a Console session.
- `poll_status` (Attributes) Live state of Anthropic's JWKS polling for this issuer. Populated on both single-issuer retrieval and list responses, including archived issuers. Typically null for inline-key issuers (no polling), or when poll status is temporarily unavailable or polling has not started yet. (see [below for nested schema](#nestedatt--poll_status))
- `updated_at` (String) When this issuer was last updated.
- `updated_by_actor_id` (String) Tagged ID (`user_`/`svac_`) of the actor that last updated this issuer.

<a id="nestedatt--jwks"></a>
### Nested Schema for `jwks`

Optional:

- `discovery` (Attributes) (see [below for nested schema](#nestedatt--jwks--discovery))
- `explicit_url` (Attributes) (see [below for nested schema](#nestedatt--jwks--explicit_url))
- `inline` (Attributes) (see [below for nested schema](#nestedatt--jwks--inline))

<a id="nestedatt--jwks--discovery"></a>
### Nested Schema for `jwks.discovery`

Optional:

- `ca_cert_pem` (String) Optional custom CA (PEM) for TLS verification of the JWKS fetch.
- `discovery_base` (String) Set when the discovery URL differs from `issuer_url`.


<a id="nestedatt--jwks--explicit_url"></a>
### Nested Schema for `jwks.explicit_url`

Optional:

- `ca_cert_pem` (String) Optional custom CA (PEM) for TLS verification of the JWKS fetch.
- `url` (String) JWKS endpoint.


<a id="nestedatt--jwks--inline"></a>
### Nested Schema for `jwks.inline`

Optional:

- `keys` (String) Inline JWK objects.



<a id="nestedatt--poll_status"></a>
### Nested Schema for `poll_status`

Read-Only:

- `consecutive_failures` (Number) Consecutive fetch failures since the last success.
- `last_fetched_at` (String) When the last successful fetch completed.
- `next_poll_at` (String) When the next fetch is scheduled. Null if paused.

## Import

Import is supported using the following syntax:

The [`terraform import` command](https://developer.hashicorp.com/terraform/cli/commands/import) can be used, for example:

```shell
terraform import anthropic_federation_issuer.example_federation_issuer '<federation_issuer_id>'
```
