---
# generated by https://github.com/hashicorp/terraform-plugin-docs
page_title: "anthropic_federation_rule Resource - Anthropic"
subcategory: ""
description: |-
  Authorization rule binding an external OIDC identity to Anthropic.
  Evaluates the match conditions and mints an OAuth access token for the
  resolved target, scoped to a single workspace where the rule is enabled
  (chosen by the caller at exchange time when the rule is enabled for more
  than one). For rules enabled via workspace_ids or
  applies_to_all_workspaces, the target service account must be a member
  of that workspace (it is implicitly a member of the default workspace);
  rules carrying only the legacy workspace_id binding do not enforce
  this.
---

# anthropic_federation_rule (Resource)

Authorization rule binding an external OIDC identity to Anthropic.

Evaluates the match conditions and mints an OAuth access token for the
resolved target, scoped to a single workspace where the rule is enabled
(chosen by the caller at exchange time when the rule is enabled for more
than one). For rules enabled via `workspace_ids` or
`applies_to_all_workspaces`, the target service account must be a member
of that workspace (it is implicitly a member of the default workspace);
rules carrying only the legacy `workspace_id` binding do not enforce
this.

## Example Usage

```terraform
resource "anthropic_federation_rule" "example_federation_rule" {
  issuer_id = "fdis_01SDCCSbTxrXDpWc1phhtcfK"
  match = {
    claims = {
      event_name          = "push"
      ref                 = "refs/heads/main"
      repository_id       = "123456789"
      repository_owner_id = "987654321"
    }
  }
  name        = "prod-deploy-pipeline"
  oauth_scope = "workspace:developer"
  target = {
    service_account = { service_account_id = "svac_01SDCCSbTxrXDpWc1phhtcfK" }
  }
  workspace_id = "wrkspc_01AbCdEfGhJkLmNpQrStUvWx"
}
```

<!-- schema generated by tfplugindocs -->
## Schema

### Required

- `issuer_id` (String) Tagged ID of the federation issuer.
Cannot be updated in place: changing it replaces (destroys and re-creates) the resource.
- `match` (Attributes) Conditions the verified JWT must satisfy for this rule to apply. At least one of `subject_prefix` (other than a wildcard-only value like `*`), `claims`, or `condition` is required; `audience` alone is not sufficient, and neither is an `iss` entry in `claims` that equals the issuer's own `issuer_url`. (see [below for nested schema](#nestedatt--match))
- `name` (String) Slug identifier (lowercase, digits, hyphens). Unique within the organization; a duplicate name returns 409.
- `oauth_scope` (String) Space-separated OAuth scopes. OAuth callers may only set `workspace:developer` or `workspace:inference`; other scopes (such as `org:admin`) require a Console session.
- `target` (Attributes) Identity that tokens minted via this rule act as. Currently always a `service_account` target. (see [below for nested schema](#nestedatt--target))

### Optional

- `applies_to_all_workspaces` (Boolean) When true, enable this rule for every workspace in the org (including workspaces created later).
- `deletion_protection` (Boolean) Whether Terraform refuses to destroy or replace the federation rule, which archives it. Defaults to `true`. To destroy or replace it, set this to `false` and apply that change first.
- `description` (String) Optional free-text description.
- `token_lifetime_seconds` (Number) Lifetime in seconds for access tokens minted via this rule (60-86400). Defaults to 3600 (1h). Minted tokens are capped at `max(60, min(this value, 2 × remaining assertion validity))` seconds.
Removing it from the configuration keeps the current value.
- `workspace_id` (String) ID of the workspace to enable this rule in. Required unless `applies_to_all_workspaces` is `true`. Changing it disables the rule in the old workspace. Removing it leaves the rule's workspaces as they are. To add workspaces, use `anthropic_federation_rule_workspace`.

### Read-Only

- `archived_at` (String) If set, this rule is archived and rejects token exchange.
- `archived_by_actor_id` (String) Tagged ID (`user_`/`svac_`) of the actor that archived this rule.
- `created_at` (String) When this rule was created.
- `created_by_actor_id` (String) Tagged ID (`user_`/`svac_`) of the actor that created this rule.
- `id` (String) Tagged ID of the federation rule.
- `issuer_name` (String) Issuer's display name at read time.
- `updated_at` (String) When this rule was last updated.
- `updated_by_actor_id` (String) Tagged ID (`user_`/`svac_`) of the actor that last updated this rule.
- `workspace_ids` (List of String) Tagged IDs of the workspaces this rule is enabled for. May be empty for older rules that only carry the legacy `workspace_id` binding. Ignored at exchange time when `applies_to_all_workspaces` is true (the list may still be non-empty).

<a id="nestedatt--match"></a>
### Nested Schema for `match`

Optional:

- `audience` (String) Exact match against the `aud` claim (any element if array). When omitted, the JWT's `aud` must still equal Anthropic's expected audience for the issuer; setting this field overrides that default.
- `claims` (Map of String) Exact-match `{claim: value}` pairs against top-level claims. Only string-valued claims can be matched; use `condition` for non-string claims.
- `condition` (String) CEL expression over claims for logic the structural fields can't express. Must evaluate to a boolean and may reference only the `claims` variable; a constant-true expression (such as `true`) is rejected with 400.
- `subject_prefix` (String) Match the verified JWT `sub` claim. Exact match unless the value ends with `*`, in which case it is a prefix match. Example: `repo:my-org/my-repo:ref:refs/heads/main`.


<a id="nestedatt--target"></a>
### Nested Schema for `target`

Required:

- `service_account` (Attributes) (see [below for nested schema](#nestedatt--target--service_account))

<a id="nestedatt--target--service_account"></a>
### Nested Schema for `target.service_account`

Optional:

- `service_account_id` (String) Tagged ID of the service account to mint tokens for.

Read-Only:

- `service_account_name` (String) Service account's display name at read time. Ignored on writes.

## Import

Import is supported using the following syntax:

The [`terraform import` command](https://developer.hashicorp.com/terraform/cli/commands/import) can be used, for example:

```shell
terraform import anthropic_federation_rule.example_federation_rule '<federation_rule_id>'
```
