---
# generated by https://github.com/hashicorp/terraform-plugin-docs
page_title: "anthropic_federation_rule_workspace Resource - Anthropic"
subcategory: ""
description: |-
  
---

# anthropic_federation_rule_workspace (Resource)



## Example Usage

```terraform
resource "anthropic_federation_rule_workspace" "example_federation_rule_workspace" {
  federation_rule_id = anthropic_federation_rule.example_federation_rule.id
  workspace_id       = "wrkspc_01AbCdEfGhJkLmNpQrStUvWx"
}
```

<!-- schema generated by tfplugindocs -->
## Schema

### Required

- `federation_rule_id` (String) ID of the federation rule.
Cannot be updated in place: changing it replaces (destroys and re-creates) the resource.
- `workspace_id` (String) Tagged ID of the workspace to enable this rule for.
Cannot be updated in place: changing it replaces (destroys and re-creates) the resource.

### Read-Only

- `created_at` (String) When this workspace was enabled for the rule.
- `created_by_actor_id` (String) Tagged ID (`user_...` or `svac_...`) of the actor that enabled this workspace for the rule, if known.
- `id` (String) Tagged ID of the workspace to enable this rule for.
- `workspace_name` (String) Workspace display name. Populated when listing; null in the enable response.

## Import

Import is supported using the following syntax:

The [`terraform import` command](https://developer.hashicorp.com/terraform/cli/commands/import) can be used, for example:

```shell
terraform import anthropic_federation_rule_workspace.example_federation_rule_workspace '<federation_rule_id>/<workspace_id>'
```
