---
# generated by https://github.com/hashicorp/terraform-plugin-docs
page_title: "anthropic_rbac_group Resource - Anthropic"
subcategory: ""
description: |-
  
---

# anthropic_rbac_group (Resource)



## Example Usage

```terraform
resource "anthropic_rbac_group" "example_rbac_group" {
  name = "Engineering"
}
```

<!-- schema generated by tfplugindocs -->
## Schema

### Required

- `name` (String) Name of the RBAC Group. Not uniqueness-enforced.

### Optional

- `deletion_protection` (Boolean) Whether Terraform refuses to destroy or replace the RBAC group, which deletes it. Defaults to `true`. To destroy or replace it, set this to `false` and apply that change first.

### Read-Only

- `created_at` (String) RFC 3339 timestamp of when the RBAC Group was created.
- `id` (String) ID of the RBAC Group.
- `role_ids` (List of String) RBAC Role IDs attached to this RBAC Group. Role attachment is managed in the admin settings and is read-only on this API. `null` means role data was temporarily unavailable — retry to distinguish from an empty list.
- `source_type` (String) How the RBAC Group was created: `"direct"` for groups created directly (for example, in the organization's admin settings), `"scim"` for groups provisioned by the identity provider.
Available values: "direct", "scim".
- `updated_at` (String) RFC 3339 timestamp of when the RBAC Group was last updated.

## Import

Import is supported using the following syntax:

The [`terraform import` command](https://developer.hashicorp.com/terraform/cli/commands/import) can be used, for example:

```shell
terraform import anthropic_rbac_group.example_rbac_group '<rbac_group_id>'
```
