---
# generated by https://github.com/hashicorp/terraform-plugin-docs
page_title: "anthropic_rbac_group_member Resource - Anthropic"
subcategory: ""
description: |-
  
---

# anthropic_rbac_group_member (Resource)



## Example Usage

```terraform
resource "anthropic_rbac_group_member" "example_rbac_group_member" {
  rbac_group_id = anthropic_rbac_group.example_rbac_group.id
  user_id       = "user_01WxYzAbCdEfGhJkMnPqRsTu"
}
```

<!-- schema generated by tfplugindocs -->
## Schema

### Required

- `rbac_group_id` (String) ID of the RBAC Group.
Cannot be updated in place: changing it replaces (destroys and re-creates) the resource.
- `user_id` (String) ID of the User.
Cannot be updated in place: changing it replaces (destroys and re-creates) the resource.

### Read-Only

- `created_at` (String) RFC 3339 timestamp of when the User was added to the RBAC Group.
- `email` (String) Email of the User.
- `id` (String) ID of the User.

## Import

Import is supported using the following syntax:

The [`terraform import` command](https://developer.hashicorp.com/terraform/cli/commands/import) can be used, for example:

```shell
terraform import anthropic_rbac_group_member.example_rbac_group_member '<rbac_group_id>/<user_id>'
```
