---
# generated by https://github.com/hashicorp/terraform-plugin-docs
page_title: "anthropic_service_account Resource - Anthropic"
subcategory: ""
description: |-
  Named non-human identity within the caller's organization.
  A service account is a pure identity: name + org. Authorization lives on
  whatever references it (federation rules).
---

# anthropic_service_account (Resource)

Named non-human identity within the caller's organization.

A service account is a pure identity: name + org. Authorization lives on
whatever references it (federation rules).

## Example Usage

```terraform
resource "anthropic_service_account" "example_service_account" {
  name = "ci-deploy-bot"
}
```

<!-- schema generated by tfplugindocs -->
## Schema

### Required

- `name` (String) Slug identifier (lowercase, digits, hyphens). Unique within the organization; a duplicate name returns 409.
Cannot be updated in place: changing it replaces (destroys and re-creates) the resource.

### Optional

- `deletion_protection` (Boolean) Whether Terraform refuses to destroy or replace the service account, which archives it. Defaults to `true`. To destroy or replace it, set this to `false` and apply that change first.
- `description` (String) Optional free-text description.
- `organization_role` (String) Org-level role. Defaults to `developer`.
Available values: "admin", "developer".
Removing it from the configuration keeps the current value.

### Read-Only

- `archived_at` (String) If set, this service account is archived.
- `archived_by_actor_id` (String) Tagged ID (`user_`/`svac_`) of the actor that archived this service account.
- `created_at` (String) When this service account was created.
- `created_by_actor_id` (String) Tagged ID (`user_`/`svac_`) of the actor that created this service account.
- `id` (String) Tagged ID of the service account.
- `updated_at` (String) When this service account was last updated.
- `updated_by_actor_id` (String) Tagged ID (`user_`/`svac_`) of the actor that last updated this service account.

## Import

Import is supported using the following syntax:

The [`terraform import` command](https://developer.hashicorp.com/terraform/cli/commands/import) can be used, for example:

```shell
terraform import anthropic_service_account.example_service_account '<service_account_id>'
```
