---
# generated by https://github.com/hashicorp/terraform-plugin-docs
page_title: "anthropic_skill Resource - Anthropic"
subcategory: ""
description: |-
  A Claude skill: a directory of files with a SKILL.md at its root. Changing a file publishes a new version. Changing the name in SKILL.md, together with its directory, replaces the skill. Destroying or replacing the skill deletes every published version. If someone publishes a version outside Terraform, the next apply publishes your files again.
---

# anthropic_skill (Resource)

A Claude skill: a directory of files with a `SKILL.md` at its root. Changing a file publishes a new version. Changing the `name` in `SKILL.md`, together with its directory, replaces the skill. Destroying or replacing the skill deletes every published version. If someone publishes a version outside Terraform, the next apply publishes your files again.

## Example Usage

```terraform
resource "anthropic_skill" "example_skill" {
  display_name = "House SQL style"

  # Put all files in one top-level directory, with SKILL.md at its root.
  file {
    path    = "sql-style/SKILL.md"
    content = <<-EOT
      ---
      name: sql-style
      description: Write SQL that follows the team's house style.
      ---

      Lowercase keywords, one clause per line, CTEs over nested subqueries.
    EOT
  }

  file {
    path    = "sql-style/conventions.md"
    content = "- lowercase keywords\n- one clause per line\n- prefer CTEs\n"
  }
}

# Publishes every file under runbooks/. The directory's name must match the
# `name` in runbooks/SKILL.md.
resource "anthropic_skill" "from_directory" {
  dynamic "file" {
    for_each = fileset(path.module, "runbooks/**")
    content {
      path   = file.value
      source = "${path.module}/${file.value}"
    }
  }
}
```

<!-- schema generated by tfplugindocs -->
## Schema

### Optional

- `deletion_protection` (Boolean) Whether Terraform refuses to destroy or replace the skill, which deletes it. Defaults to `true`. To destroy or replace it, set this to `false` and apply that change first.
- `display_name` (String) Single-line label for the skill, at most 255 characters. Defaults to the `name` in `SKILL.md`. Changing it replaces the skill, which deletes every published version.
- `file` (Block Set) A file in the skill. Put all files in one top-level directory, with `SKILL.md` at its root. Declare every file, because a new version contains only the files declared here. (see [below for nested schema](#nestedblock--file))

### Read-Only

- `created_at` (String) When the skill was created.
- `id` (String) Unique identifier for the skill.
- `latest_version_id` (String) ID of the skill's newest version.
- `source` (String) Where the skill comes from: `custom` for a skill that Terraform manages.
- `source_sha256` (Map of String) The SHA-256 of each file whose content comes from `source`, as lowercase hex, keyed by the file's `path`.
- `type` (String) Object type.
- `updated_at` (String) When the skill (its latest version) was last updated.

<a id="nestedblock--file"></a>
### Nested Schema for `file`

Required:

- `path` (String) Path of the file in the skill, such as `"my-skill/SKILL.md"`.

Optional:

- `content` (String) The file's content as UTF-8 text. Set exactly one of `content` and `source`.
- `source` (String) Path of a file on disk to upload, such as `"${path.module}/files/template.xlsx"`. Use it for binary or large files. State stores only the file's SHA-256. Set exactly one of `content` and `source`.

## Import

Import is supported using the following syntax:

The [`terraform import` command](https://developer.hashicorp.com/terraform/cli/commands/import) can be used, for example:

```shell
terraform import anthropic_skill.example_skill '<skill_id>'
```
