---
# generated by https://github.com/hashicorp/terraform-plugin-docs
page_title: "anthropic_telemetry_destination Resource - Anthropic"
subcategory: ""
description: |-
  An OpenTelemetry destination: an OTLP/HTTP endpoint, the request headers sent with every delivery to it, what the exported spans contain, and which workspaces it covers. A destination belongs to an organization. A workspace's spans go to every enabled destination that covers it.
  Write-only arguments are never stored in Terraform state or shown in plan output, and setting one needs Terraform 1.11 or later. Terraform cannot see when a write-only value changes, so to send a new value, also change the argument's _wo_version companion.
---

# anthropic_telemetry_destination (Resource)

An OpenTelemetry destination: an OTLP/HTTP endpoint, the request headers sent with every delivery to it, what the exported spans contain, and which workspaces it covers. A destination belongs to an organization. A workspace's spans go to every enabled destination that covers it.

Write-only arguments are never stored in Terraform state or shown in plan output, and setting one needs Terraform 1.11 or later. Terraform cannot see when a write-only value changes, so to send a new value, also change the argument's `_wo_version` companion.

## Example Usage

```terraform
resource "anthropic_telemetry_destination" "example_telemetry_destination" {
  endpoint_url = "https://gateway.example.com"
  workspaces   = { all = {} }
}
```

<!-- schema generated by tfplugindocs -->
## Schema

### Required

- `endpoint_url` (String) The base URL of your collector's OTLP/HTTP endpoint, for example `https://gateway.example.com`.

The URL must use `https` and a hostname, not an IP address. The port, if given, must be 443. The URL must not contain a query string, a fragment, or a username and password. At most 2,048 characters.

A path prefix, such as `/otlp`, is allowed. Don't include the per-signal path (`/v1/traces`), because the API appends it on delivery. If your collector takes traces on another path, also set `traces.endpoint_url`.
- `workspaces` (Attributes) Which of the organization's workspaces the destination covers.

`all` covers every current and future workspace. `exclude` does the same but skips the ones you list. On Claude Platform on AWS, both apply to every Region.

A workspace added to or removed from the list outside Terraform shows in the plan, and the apply undoes that change, which can start or stop that workspace's export. If the list is managed outside Terraform, set `lifecycle { ignore_changes = [workspaces] }`. A configuration can list at most 100 workspaces; to cover more, use `all`, or `exclude` with the workspaces to leave out.

On Claude Platform on AWS, Terraform needs the `ListAccountTelemetryDestinationWorkspaces` action to read the list; without it, Terraform warns and does not see changes to the list. Terraform sees only the workspaces of your account and Region. An apply that replaces the destination or switches between `all`, `include`, and `exclude` can remove the others from the list, and the plan does not show that. (see [below for nested schema](#nestedatt--workspaces))

### Optional

> **NOTE**: [Write-only arguments](https://developer.hashicorp.com/terraform/language/resources/ephemeral#write-only-arguments) are supported in Terraform 1.11 and later.

- `display_name` (String) Human-readable name for the destination. Optional. 1 to 255 characters.
- `headers_wo` (Map of String, Sensitive, [Write-only](https://developer.hashicorp.com/terraform/language/resources/ephemeral#write-only-arguments)) Request headers that the API sends with every delivery, typically your collector's authentication header (for example `authorization`).

The API never returns the values. Reads show only `header_names`.

At most 20 headers. Names are at most 128 characters. Two names can't differ only in case. Values are printable ASCII, at most 4,096 characters, and can't begin or end with a space. Names and values together are at most 16,384 bytes.

Reserved names are rejected, for example `host`, `cookie`, `user-agent`, and names that start with `content-`, `proxy-`, `x-forwarded-`, or `anthropic-`. For this check, `_` in a name counts as `-`.

Terraform doesn't store the header values. To add, change or remove a header, change the configuration and also change `headers_wo_version`: the provider then sends every configured header and removes the others.

If you change the scheme, host, or port of `endpoint_url`, change `headers_wo_version` in the same apply, or replace the resource (`terraform apply -replace`). If you do not, the API removes all headers from the destination, `header_names` reads back empty, and the provider does not send the headers again until you change `headers_wo_version`.
- `headers_wo_version` (Number) Terraform never stores `headers_wo`, so it cannot tell when the value changes. Set this to any number and change it whenever `headers_wo` changes: a change sends the configured `headers_wo` to the API in place. It is not sent to the API itself.
- `traces` (Attributes) The settings for the traces that the destination receives. If you leave it out, every setting takes its default. (see [below for nested schema](#nestedatt--traces))

### Read-Only

- `created_at` (String) Time the destination was created.
- `delivery_health` (Attributes) The most recent delivery results for this destination. (see [below for nested schema](#nestedatt--delivery_health))
- `header_names` (List of String) Names of the registered request headers. Header values are write-only and are never returned.
- `id` (String) The unique ID of the destination (`tdst_...`).
- `state` (Attributes) Whether the destination receives deliveries.

Terraform does not change `state`. To enable a destination again after the API disables it, use the Console or the API. `terraform apply -replace` also gives an enabled destination, but it deletes the old one first, so export stops if the API refuses the new one. (see [below for nested schema](#nestedatt--state))
- `updated_at` (String) Time of the last change to the destination's configuration or state. Changes to `delivery_health` don't change it.

An update that sets a header value always changes it, even when the value is the same as before. Adding or removing a single workspace on the destination's list doesn't change it. An update that changes the list does.

<a id="nestedatt--workspaces"></a>
### Nested Schema for `workspaces`

Optional:

- `all` (Attributes) (see [below for nested schema](#nestedatt--workspaces--all))
- `exclude` (Attributes) (see [below for nested schema](#nestedatt--workspaces--exclude))
- `include` (Attributes) (see [below for nested schema](#nestedatt--workspaces--include))

<a id="nestedatt--workspaces--all"></a>
### Nested Schema for `workspaces.all`


<a id="nestedatt--workspaces--exclude"></a>
### Nested Schema for `workspaces.exclude`

Optional:

- `workspace_ids` (Set of String) The IDs of the workspaces on the destination's list (`wrkspc_...`), at most 100. Without IDs, `include` covers no workspace and `exclude` covers all of them. The order of the IDs does not count. An archived workspace can't be added. One already on the list can stay, but a replacement fails until you remove it from the configuration.


<a id="nestedatt--workspaces--include"></a>
### Nested Schema for `workspaces.include`

Optional:

- `workspace_ids` (Set of String) The IDs of the workspaces on the destination's list (`wrkspc_...`), at most 100. Without IDs, `include` covers no workspace and `exclude` covers all of them. The order of the IDs does not count. An archived workspace can't be added. One already on the list can stay, but a replacement fails until you remove it from the configuration.



<a id="nestedatt--traces"></a>
### Nested Schema for `traces`

Optional:

- `content_mode` (String) What the exported spans contain. Defaults to `metadata_only` on create.

On update, `null` sets `metadata_only`.

In Terraform, if you remove `content_mode` from the configuration, the destination keeps its current value, so a destination set to `content` keeps exporting content. To go back, set `content_mode = "metadata_only"` explicitly.

`content` adds model prompts, responses, and tool inputs and outputs.
Available values: "metadata_only", "content".
- `enabled` (Boolean) Whether the destination receives traces. Defaults to true on create. It cannot be null.

In Terraform, if you remove `enabled` from the configuration, the destination keeps its current value. To turn traces back on, set `enabled = true` explicitly.
- `endpoint_url` (String) The full URL of your collector's traces endpoint, for a collector that takes traces on a path other than `/v1/traces`. The API posts traces to it exactly as given and appends nothing.

The same rules as for the destination's `endpoint_url` apply, except that any path is allowed. It must have the same scheme, host, and port as the destination's `endpoint_url`. At most 2,048 characters.

On create, `null` is the same as leaving it out. On update, `null` removes it. The API then posts traces to the destination's `endpoint_url` with `/v1/traces` appended. A change of this URL alone keeps the registered headers.
- `max_content_bytes` (Number) The most bytes of content that one exported span can contain, from 1 up to the API's maximum. `null` sets no bound, so only the API's maximum applies.

On create, leaving it out is the same as `null`. The error for a value above the maximum states the maximum.


<a id="nestedatt--delivery_health"></a>
### Nested Schema for `delivery_health`

Read-Only:

- `traces` (Attributes) The most recent results of the deliveries of spans to this destination. (see [below for nested schema](#nestedatt--delivery_health--traces))

<a id="nestedatt--delivery_health--traces"></a>
### Nested Schema for `delivery_health.traces`

Read-Only:

- `last_error` (String) A message that describes the most recent failed delivery to the destination, or `null` if no delivery has failed yet.

Examples are `temporary DNS failure`, `TLS failure`, `timeout`, `connection failure`, `invalid address`, `HTTP error (status 503)`, and `redirect (status 301)`. The message is `invalid address` both for a hostname that doesn't exist and for an address that isn't publicly routable. It never contains the endpoint's response body, a header value, a network address, or TLS details.

`last_error` and `last_error_at` always change together. A later successful delivery doesn't clear them. If `last_success_at` is later than `last_error_at`, a delivery has succeeded since this failure.

See the [OpenTelemetry export guide](https://platform.claude.com/docs/en/manage-claude/opentelemetry/api#delivery-errors) to learn the likely cause of each error.
- `last_error_at` (String) Time of the failure that `last_error` describes. Changes together with `last_error`. Null until a delivery first fails.
- `last_success_at` (String) Time of the most recent successful delivery to the destination, or `null` if no delivery has succeeded yet.



<a id="nestedatt--state"></a>
### Nested Schema for `state`

Read-Only:

- `disabled` (Attributes) (see [below for nested schema](#nestedatt--state--disabled))
- `enabled` (Attributes) (see [below for nested schema](#nestedatt--state--enabled))

<a id="nestedatt--state--disabled"></a>
### Nested Schema for `state.disabled`

Read-Only:

- `reason` (Attributes) Whether a caller or the API disabled the destination and, when the API did, why. Read-only. (see [below for nested schema](#nestedatt--state--disabled--reason))

<a id="nestedatt--state--disabled--reason"></a>
### Nested Schema for `state.disabled.reason`

Read-Only:

- `caller` (Attributes) (see [below for nested schema](#nestedatt--state--disabled--reason--caller))
- `invalid_address` (Attributes) (see [below for nested schema](#nestedatt--state--disabled--reason--invalid_address))
- `redirect` (Attributes) (see [below for nested schema](#nestedatt--state--disabled--reason--redirect))
- `sustained_failure` (Attributes) (see [below for nested schema](#nestedatt--state--disabled--reason--sustained_failure))

<a id="nestedatt--state--disabled--reason--caller"></a>
### Nested Schema for `state.disabled.reason.caller`


<a id="nestedatt--state--disabled--reason--invalid_address"></a>
### Nested Schema for `state.disabled.reason.invalid_address`


<a id="nestedatt--state--disabled--reason--redirect"></a>
### Nested Schema for `state.disabled.reason.redirect`


<a id="nestedatt--state--disabled--reason--sustained_failure"></a>
### Nested Schema for `state.disabled.reason.sustained_failure`




<a id="nestedatt--state--enabled"></a>
### Nested Schema for `state.enabled`

## Import

Import is supported using the following syntax:

The [`terraform import` command](https://developer.hashicorp.com/terraform/cli/commands/import) can be used, for example:

```shell
terraform import anthropic_telemetry_destination.example_telemetry_destination '<destination_id>'
```
