---
# generated by https://github.com/hashicorp/terraform-plugin-docs
page_title: "anthropic_workspace Resource - Anthropic"
subcategory: ""
description: |-
  
---

# anthropic_workspace (Resource)



## Example Usage

```terraform
resource "anthropic_workspace" "example_workspace" {
  name          = "Workspace Name"
  display_color = "#6C5BB9"
  tags = {
    env  = "prod"
    team = "platform"
  }
}
```

<!-- schema generated by tfplugindocs -->
## Schema

### Required

- `name` (String) Name of the Workspace.

### Optional

- `data_residency` (Attributes) Data residency configuration for the workspace. If omitted, defaults to `workspace_geo: "us"`, `allowed_inference_geos: "unrestricted"`, and `default_inference_geo: "global"`.
Removing it from the configuration keeps the current value. (see [below for nested schema](#nestedatt--data_residency))
- `deletion_protection` (Boolean) Whether Terraform refuses to destroy or replace the workspace, which archives it. Defaults to `true`. To destroy or replace it, set this to `false` and apply that change first.
- `display_color` (String) Hex color code representing the Workspace in the Anthropic Console.
- `external_key_id` (String) ID of the customer-managed encryption key (CMEK) configuration to use for this
Workspace. Setting this field requires CMEK to be enabled for your
organization. When set, data stored for this Workspace is encrypted with the
referenced key. Create key configurations with the External Keys API. On
Claude Platform on AWS the value for an AWS KMS key is the key's ARN, and your
organization's own key must be a single-Region key in the same Region as the
Workspace. If that key is outside the Workspace's AWS account, it can be attached
only by updating an active Workspace. On that platform the key is validated
against this Workspace when it is attached, so a key-policy problem is reported
as an error on this request. This field is write-once: once a key is attached to
a Workspace it cannot be detached or replaced. To rotate key material, rotate
the underlying key on your cloud KMS; the `external_key_id` stays the same.

To use a different value, create a new workspace, as another `anthropic_workspace` resource, and move over to it. A value that is not known until apply, such as the `id` of a resource that the same plan creates, passes the plan. If it turns out to be different, the apply fails and the workspace stays as it is.

A workspace and its key must have the same user profile, or both have none.
This value cannot be changed once it is set: a plan that changes it fails.
- `tags` (Map of String) User-defined tags as string key-value pairs. Keys may not begin with `anthropic`.
- `user_profile_id` (String) ID of a user profile to attach to the Workspace. Every inference request through the Workspace must then name this user profile; the API rejects a request that names none or a different one. The user profile can't be replaced or removed later, and it can't be deleted until every Workspace that has it is archived.

To use a different value, create a new workspace, as another `anthropic_workspace` resource, and move over to it. A value that is not known until apply, such as the `id` of a resource that the same plan creates, passes the plan. If it turns out to be different, the apply fails and the workspace stays as it is.

A workspace and its key must have the same user profile, or both have none.
This value cannot be changed once it is set: a plan that changes it fails.

### Read-Only

- `archived_at` (String) RFC 3339 datetime string indicating when the Workspace was archived, or `null` if the Workspace is not archived.
- `compartment_id` (String) Identifier for this Workspace's encryption compartment. When you configure an
AWS KMS customer-managed encryption key (CMEK) that isn't bound to a user
profile, reference this value in your KMS key-policy condition so the key is
scoped to this compartment. On GCP and Azure, Anthropic enforces the compartment
binding automatically; you do not need to reference this value in your key
configuration. See the CMEK integration guide for the required key
configuration; unless your organization is on Claude Platform on AWS, it
includes a separate value used during key validation. On Claude Platform on AWS
there is no separate validation value: your organization's own key is validated
against this Workspace's own value when it is attached, so if its key policy
uses the compartment condition, add this value to it before attaching the key.
- `created_at` (String) RFC 3339 datetime string indicating when the Workspace was created.
- `id` (String) ID of the Workspace.

<a id="nestedatt--data_residency"></a>
### Nested Schema for `data_residency`

Optional:

- `allowed_inference_geos` (List of String) Permitted inference geo values. Defaults to 'unrestricted' if omitted, which allows all geos. Use the string 'unrestricted' to allow all geos, or a list of specific geos.
Here the API value "unrestricted" is the one-element list `["unrestricted"]`.
Removing it from the configuration keeps the current value.
- `default_inference_geo` (String) Default inference geo applied when requests omit the parameter. Defaults to 'global' if omitted. Must be a member of `allowed_inference_geos` unless `allowed_inference_geos` is `"unrestricted"`.
Available values: "global", "us".
Removing it from the configuration keeps the current value.
- `workspace_geo` (String) Geographic region for workspace data storage. Immutable after creation. Defaults to 'us' if omitted.
Available values: "us".
This value can only be set when the resource is created: a plan that changes it fails.

## Import

Import is supported using the following syntax:

The [`terraform import` command](https://developer.hashicorp.com/terraform/cli/commands/import) can be used, for example:

```shell
terraform import anthropic_workspace.example_workspace '<workspace_id>'
```
