---
# generated by https://github.com/hashicorp/terraform-plugin-docs
page_title: "anthropic_workspace_member Resource - Anthropic"
subcategory: ""
description: |-
  
---

# anthropic_workspace_member (Resource)



## Example Usage

```terraform
resource "anthropic_workspace_member" "example_workspace_member" {
  workspace_id   = anthropic_workspace.example_workspace.id
  user_id        = "user_01WxYzAbCdEfGhJkMnPqRsTu"
  workspace_role = "workspace_admin"
}
```

<!-- schema generated by tfplugindocs -->
## Schema

### Required

- `user_id` (String) ID of the User.
Cannot be updated in place: changing it replaces (destroys and re-creates) the resource.
- `workspace_id` (String) ID of the Workspace.
Cannot be updated in place: changing it replaces (destroys and re-creates) the resource.
- `workspace_role` (String) Role of the new Workspace Member. Cannot be `workspace_billing`.
Available values: "workspace_admin", "workspace_developer", "workspace_restricted_developer", "workspace_user".

### Read-Only

- `id` (String) ID of the User.

## Import

Import is supported using the following syntax:

The [`terraform import` command](https://developer.hashicorp.com/terraform/cli/commands/import) can be used, for example:

```shell
terraform import anthropic_workspace_member.example_workspace_member '<workspace_id>/<user_id>'
```
