---
# generated by https://github.com/hashicorp/terraform-plugin-docs
page_title: "anthropic_workspace_service_account Resource - Anthropic"
subcategory: ""
description: |-
  
---

# anthropic_workspace_service_account (Resource)



## Example Usage

```terraform
resource "anthropic_workspace_service_account" "example_workspace_service_account" {
  workspace_id       = anthropic_workspace.example_workspace.id
  service_account_id = "svac_01SDCCSbTxrXDpWc1phhtcfK"
  workspace_role     = "workspace_admin"
}
```

<!-- schema generated by tfplugindocs -->
## Schema

### Required

- `service_account_id` (String) Tagged service account ID to add.
Cannot be updated in place: changing it replaces (destroys and re-creates) the resource.
- `workspace_id` (String) ID of the workspace.
Cannot be updated in place: changing it replaces (destroys and re-creates) the resource.
- `workspace_role` (String) Role to assign to the service account in this workspace.
Available values: "workspace_admin", "workspace_developer", "workspace_restricted_developer", "workspace_user".

### Read-Only

- `created_by_actor_id` (String) Tagged ID (`user_...`/`svac_...`) of the actor who created this membership.
- `id` (String) Tagged service account ID to add.
- `implicit` (Boolean) True when this is the implicit default-workspace membership every service account has when no explicit membership exists. Implicit memberships have role `workspace_user` and cannot be removed.

## Import

Import is supported using the following syntax:

The [`terraform import` command](https://developer.hashicorp.com/terraform/cli/commands/import) can be used, for example:

```shell
terraform import anthropic_workspace_service_account.example_workspace_service_account '<workspace_id>/<service_account_id>'
```
